---
description: View or update the catalyst calendar
argument-hint: "[timeframe, e.g. 'next 2 weeks']"
---

Load the `catalyst-calendar` skill to build or review upcoming catalysts across the coverage universe.

If a timeframe is provided, use it. Otherwise default to the next 2 weeks.
