---
description: Build a pre-earnings preview with scenarios
argument-hint: "[company ticker]"
---

Load the `earnings-preview` skill and build a pre-earnings analysis with consensus estimates, key metrics to watch, and bull/base/bear scenarios.

If a ticker is provided, use it. Otherwise ask the user which company is reporting.
