---
description: Create an initiating coverage report
argument-hint: "[company ticker]"
---

Load the `initiating-coverage` skill and begin the 5-task workflow to create an institutional-quality initiation report.

If a ticker is provided, use it. Otherwise ask the user which company to initiate on.
