---
description: Update a financial model with new data
argument-hint: "[company ticker]"
---

Load the `model-update` skill and plug in new earnings, guidance, or revised assumptions.

If a ticker is provided, use it. Otherwise ask the user which model to update and what changed.
