---
description: Draft a morning meeting note
argument-hint: ""
---

Load the `morning-note` skill and draft a concise morning note covering overnight developments, earnings reactions, and trade ideas across the coverage universe.
