---
description: Run a stock screen or generate investment ideas
argument-hint: "[screen criteria, e.g. 'undervalued midcap tech']"
---

Load the `idea-generation` skill and run quantitative screens or thematic sweeps to surface new investment ideas.

If criteria are provided, use them. Otherwise ask the user what they're looking for (long/short, sector, style, theme).
