---
description: Create a sector overview report
argument-hint: "[sector or industry]"
---

Load the `sector-overview` skill and create an industry landscape report covering market sizing, competitive dynamics, and investment implications.

If a sector is provided, use it. Otherwise ask the user which industry to cover.
