---
description: Create or update an investment thesis
argument-hint: "[company ticker]"
---

Load the `thesis-tracker` skill to create a new thesis or update an existing one with new data points.

If a ticker is provided, use it. Otherwise ask the user which position to review.
