---
name: catalyst-calendar
description: Build and maintain a calendar of upcoming catalysts across a coverage universe — earnings dates, conferences, product launches, regulatory decisions, and macro events. Helps prioritize attention and position ahead of events. Triggers on "catalyst calendar", "upcoming events", "what's coming up", "earnings calendar", "event calendar", or "catalyst tracker".
---

# Catalyst Calendar

## Workflow

### Step 1: Define Coverage Universe

- List of companies to track (tickers or names)
- Sector / industry focus
- Include macro events? (Fed meetings, economic data, regulatory deadlines)
- Time horizon (next 2 weeks, month, quarter)

### Step 2: Gather Catalysts

For each company, identify upcoming events:

**Earnings & Financial Events**
- Quarterly earnings date and time (pre/post market)
- Annual shareholder meeting
- Investor day / analyst day
- Capital markets day
- Debt maturity / refinancing dates

**Corporate Events**
- Product launches or announcements
- FDA approvals / regulatory decisions
- Contract renewals or expirations
- M&A milestones (close dates, regulatory approvals)
- Management transitions
- Insider trading windows (lockup expirations)

**Industry Events**
- Major conferences (dates, which companies presenting)
- Trade shows and expos
- Regulatory comment periods or rulings
- Industry data releases (monthly sales, traffic, etc.)

**Macro Events**
- Fed meetings (FOMC dates)
- Jobs report, CPI, GDP releases
- Central bank decisions (ECB, BOJ, etc.)
- Geopolitical events with market impact

### Step 3: Calendar View

| Date | Event | Company/Sector | Type | Impact (H/M/L) | Our Positioning | Notes |
|------|-------|---------------|------|-----------------|----------------|-------|
| | | | Earnings/Corp/Industry/Macro | | Long/Short/Neutral | |

### Step 4: Weekly Preview

Each week, generate a forward-looking summary:

**This Week's Key Events:**
1. [Day]: [Company] Q[X] earnings — consensus [$X EPS], our estimate [$X], key focus: [metric]
2. [Day]: [Event] — why it matters for [stocks]
3. [Day]: [Macro release] — expectations and positioning

**Next Week Preview:**
- Early heads-up on important events coming

**Position Implications:**
- Events that could move specific positions
- Any pre-positioning recommended
- Risk management ahead of binary events

### Step 5: Output

- Excel workbook with calendar view and sortable columns
- Weekly preview email/note (markdown)
- Optional: integration with Google Calendar

## Important Notes

- Earnings dates shift — verify against company IR pages and Bloomberg/FactSet closer to the date
- Pre-announce risk: track companies with a history of pre-announcing (positive or negative)
- Conference attendance lists are valuable — which companies are presenting and which are conspicuously absent?
- Some catalysts are recurring (monthly industry data) — build a template and auto-populate
- Color-code by impact level: Red = high impact, Yellow = moderate, Green = routine
- Archive past catalysts with the actual outcome — builds pattern recognition over time
