# Quality Control Checklist for Initiation Reports

Before delivering an initiation report, verify all items below are complete.

## Critical Minimums - Reports Must Meet These

**CRITICAL DO NOT DELIVER IF:**
- ❌ DOCX report fewer than 30 pages → INCOMPLETE
- ❌ Fewer than 25 embedded charts → INCOMPLETE
- ❌ Fewer than 12 comprehensive tables → INCOMPLETE
- ❌ Fewer than 10,000 words → INCOMPLETE
- ❌ No XLS financial model → MISSING DELIVERABLE
- ❌ Charts are text descriptions, not actual PNG/JPG files → MAJOR FAILURE

## Deliverables Checklist

- [ ] DOCX report file created
- [ ] XLS financial model file created
- [ ] Both files named properly: `[Company]_Initiation_Report_[Date].docx` and `[Company]_Financial_Model_[Date].xlsx`

## DOCX Report - Length & Content

**Length Verification:**
- [ ] Report is 30-50 pages (count pages in final document)
- [ ] Word count is 10,000-15,000 words
- [ ] If under 30 pages: STOP and add more content

**Visual Elements:**
- [ ] 25-35 charts embedded (count them: _____ charts)
- [ ] All charts are actual PNG/JPG image files (NOT text descriptions)
- [ ] 12-20 comprehensive tables included (count them: _____ tables)
- [ ] Charts and tables interspersed throughout, not grouped at end

**Chart Requirements:**
- [ ] Revenue by product chart: Stacked Area format ✓
- [ ] Revenue by geography chart: Stacked Bar format ✓
- [ ] DCF sensitivity: 2-way Heat Map with color coding ✓
- [ ] Valuation football field: Horizontal bar chart ✓
- [ ] All other charts are actual image files ✓

**Table Requirements:**
- [ ] Full Income Statement (40-50 rows) with 5 years historical + 5 years projected
- [ ] Full Cash Flow Statement (30-40 rows)
- [ ] Full Balance Sheet (35-45 rows)
- [ ] Revenue by product table (20-30 rows)
- [ ] Revenue by geography table (15-20 rows)
- [ ] Revenue by channel table (10-15 rows)
- [ ] Comparable companies table with statistical summary (max/75th/median/25th/min)
- [ ] DCF calculation table (30-40 rows)
- [ ] WACC calculation table (8-10 rows)
- [ ] Two sensitivity tables
- [ ] 2-3 additional financial/competitive tables

## DOCX Report - Structure

**Page 1 Requirements:**
- [ ] "INITIATING COVERAGE" header present (NOT "Company Update")
- [ ] Thesis-focused title (NOT event-driven like "Strong Q4 Results")
- [ ] Rating box with rating, price, target price, 52-week range, market cap, EV
- [ ] 3-4 paragraph-length bullets with ■ character and bold headers
- [ ] Financial & valuation metrics table with 2-3 years historical, 2 years projected
- [ ] Table shows "A" suffix for actuals, "E" suffix for estimates
- [ ] Source lines on all visuals

**Content Sections:**
- [ ] Table of Contents (Page 2)
- [ ] Investment Thesis & Risks (3-5 pages)
- [ ] Company Overview (6-12 pages) including:
  - [ ] Company description
  - [ ] History and milestones
  - [ ] Management bios (300-400 words EACH for 3-4 executives)
  - [ ] Products/services detail
  - [ ] Competitive landscape
- [ ] Financial Analysis & Projections (10-15 pages)
- [ ] Valuation Analysis (8-12 pages)
- [ ] Assumptions section (2,000-3,000 words documenting ALL projection assumptions)
- [ ] Scenario Analysis (1,500-2,000 words with Bull/Base/Bear parameters)
- [ ] Appendices including Data Sources & References page

## DOCX Report - Formatting

**Figure & Table Formatting:**
- [ ] Every figure has caption above: "Figure X - [Company] [Descriptive Title]"
- [ ] Every figure has source line below: "Source: [Specific sources with dates]"
- [ ] Sequential figure numbering (Figure 1, 2, 3... no gaps)
- [ ] Every table has header row with shading
- [ ] Every table has source line at bottom
- [ ] All years use "A" for actual, "E" for estimate notation

**Professional Formatting:**
- [ ] Consistent fonts throughout (Calibri, Arial, or similar)
- [ ] Headers and footers with page numbers
- [ ] Dense layout: 60-80% page coverage, minimal white space
- [ ] Every page has both text AND visuals (charts or tables)
- [ ] Professional business report template used

## Citations & Sources ⭐⭐⭐ CRITICAL

**Source Attribution:**
- [ ] Every figure has specific source with document name and date
- [ ] Every table has specific source with document reference
- [ ] Key statistics throughout text have footnotes with sources
- [ ] NOT just generic "Company data" - must be specific

**Hyperlinks:** ⭐⭐⭐ MANDATORY
- [ ] ALL URLs are CLICKABLE HYPERLINKS (not plain text)
- [ ] SEC filings hyperlinked to EDGAR viewer
- [ ] Earnings transcripts hyperlinked (Seeking Alpha or company IR)
- [ ] Press releases hyperlinked to company IR page
- [ ] Presentations hyperlinked to PDF URLs
- [ ] Industry reports hyperlinked (if publicly available)
- [ ] Subscription data (Bloomberg, FactSet) noted as "(subscription required)"
- [ ] No raw URLs displayed anywhere - all formatted as hyperlinks
- [ ] Test 3-5 sample hyperlinks to ensure they work (Ctrl+Click)

**Reference Page:**
- [ ] "Data Sources & References" page at end of report
- [ ] Lists ALL sources used in report
- [ ] Sources organized by category (SEC Filings, Earnings Transcripts, etc.)
- [ ] Every source has date
- [ ] Every source has clickable hyperlink (where applicable)

## XLS Financial Model - Structure

**File Structure:**
- [ ] 15+ tabs in Excel workbook
- [ ] Tabs include: Executive Summary, Assumptions, Historical Financials, Revenue Model, Operating Expenses, Income Statement, Balance Sheet, Cash Flow, Supporting Schedules, DCF Valuation, Comps Analysis, Precedent Transactions, Scenarios, Sensitivity Analysis, Charts

**Formatting:**
- [ ] Blue text for hardcoded inputs
- [ ] Black text for formulas
- [ ] Green text for links to other sheets
- [ ] Professional formatting with borders and shading
- [ ] Clear section headers and labels

**Model Functionality:**
- [ ] All numbers flow (change assumption → entire model updates)
- [ ] DCF links to assumptions and projections
- [ ] No circular references or errors
- [ ] All important cells/ranges are named
- [ ] Sensitivity tables work dynamically

## XLS Financial Model - Content

**Projections:**
- [ ] 3-5 years historical data
- [ ] 5 years forward projections (FY+1 through FY+5)
- [ ] Revenue broken down by product, geography, channel
- [ ] Full P&L with 40-50 line items
- [ ] Full cash flow with 30-40 line items
- [ ] Full balance sheet with 35-45 line items

**Valuation:**
- [ ] Complete DCF model with all calculations shown
- [ ] WACC calculation with all components
- [ ] Terminal value calculation
- [ ] Comparable companies analysis (5-10 companies)
- [ ] Precedent transactions analysis (5-10 deals)
- [ ] Scenario analysis (Bull/Base/Bear)
- [ ] Two sensitivity tables

## Cross-File Consistency

**CRITICAL**: Numbers must match EXACTLY between DOCX and XLS

- [ ] Revenue numbers match across both files
- [ ] EPS numbers match across both files
- [ ] Margin percentages match across both files
- [ ] Valuation numbers match across both files
- [ ] Price target matches across both files
- [ ] All projected years match across both files

**Verification Method**: Spot check 10-15 key numbers between DOCX report and XLS model.

## Content Quality

**Investment Thesis:**
- [ ] 3-5 clear thesis pillars
- [ ] Each pillar supported with specific data and quantification
- [ ] Financial impact quantified for each pillar
- [ ] Catalysts identified with timelines

**Analysis Depth:**
- [ ] Comprehensive business model analysis
- [ ] Detailed competitive assessment
- [ ] 3-5 year financial trends analyzed
- [ ] 8-12 risks identified and quantified
- [ ] Management team analyzed (300-400 words per executive)

**Assumptions:**
- [ ] 2,000-3,000 words documenting ALL assumptions
- [ ] Revenue growth assumptions by category/geography
- [ ] Margin assumptions with bridge showing drivers
- [ ] Working capital assumptions
- [ ] CapEx assumptions
- [ ] Each assumption has specific quantification

**Scenarios:**
- [ ] 1,500-2,000 words on scenario analysis
- [ ] Bull case with specific parameters and catalysts
- [ ] Base case with detailed rationale
- [ ] Bear case with specific triggers
- [ ] Probability assessments for each scenario

## Writing Quality

**Style:**
- [ ] Lead with numbers ("Revenue grew 15% to $1.2B" not "Strong revenue")
- [ ] Use "vs." not "versus"
- [ ] Be direct and concise
- [ ] Professional institutional tone throughout
- [ ] No informal language

**Accuracy:**
- [ ] No typos in ticker symbol
- [ ] No typos in company name
- [ ] All dates accurate
- [ ] All calculations verified
- [ ] Charts match text descriptions
- [ ] All numbers properly formatted ($ signs, % signs, commas)

## Pre-Delivery Final Check

Run through this quick final review:

1. **Deliverables**: Both DOCX and XLS files created ✓
2. **Length**: DOCX is 30-50 pages ✓
3. **Charts**: 25-35 actual PNG/JPG files embedded ✓
4. **Tables**: 12-20 comprehensive tables included ✓
5. **Words**: 10,000-15,000 words ✓
6. **Hyperlinks**: Test 3-5 hyperlinks - all work ✓
7. **Cross-check**: Spot check 10 numbers match between DOCX and XLS ✓
8. **Page 1**: "INITIATING COVERAGE" header present ✓

If ANY item fails, DO NOT DELIVER. Go back and fix.

## Actual Count Verification

**Before delivery, fill in actual counts:**

DOCX Report:
- Page count: _____ pages (MUST BE 30-50)
- Chart count: _____ charts (MUST BE 25-35)
- Table count: _____ tables (MUST BE 12-20)
- Word count: _____ words (MUST BE 10,000-15,000)

XLS Model:
- Tab count: _____ tabs (SHOULD BE 15+)
- Model years: _____ historical + _____ projected

If any count is below minimum, STOP and add content before delivery.
