# Task 1: Company Research - Detailed Workflow

This document provides step-by-step instructions for executing Task 1 (Company Research) of the initiating-coverage skill.

## Task Overview

**Purpose**: Research company's business, management, competitive position, industry, and risks.

**Prerequisites**: ✅ None (fully independent)
- Company name or ticker symbol only

**Output**: Company Research Document (6,000-8,000 words)

---

## Data Sources to Gather

### Primary Sources (Company)
- **SEC Filings (for public companies):**
  - Latest 10-K: Business description, risk factors, MD&A, financials
  - Recent 10-Qs: Quarterly updates
  - DEF 14A (Proxy): Executive compensation, board composition
  - 8-Ks: Material events, acquisitions, management changes

- **Company Website & IR:**
  - Investor presentations
  - Earnings transcripts (last 2-3 quarters)
  - Press releases
  - Product documentation

- **For Private Companies:**
  - Company website and blog
  - Press releases and media coverage
  - LinkedIn for management bios
  - Crunchbase or PitchBook for funding history

### Secondary Sources (Industry/Competitive)
- Competitor websites and SEC filings
- Industry research reports (Gartner, Forrester, IDC, etc.)
- News articles and trade publications
- Market research reports
- LinkedIn profiles for key executives

### Key Information to Extract

**Key Information:**
- Company founding date, headquarters, employee count
- Revenue size and growth trajectory (if available)
- Product portfolio and pricing
- Customer segments and case studies
- Management backgrounds and track records
- Competitive landscape and market share
- Industry trends and growth drivers
- Regulatory considerations
- High-level financial metrics (from 10-K prose, not detailed extraction)

---

## Step-by-Step Research Workflow

### Step 1: Initial Data Collection

1. **Start with company website**
   - Read About/Company pages
   - Review product pages
   - Identify customer case studies
   - Note key metrics mentioned (employees, customers, etc.)

2. **Gather SEC filings (if public)**
   - Download latest 10-K from SEC EDGAR
   - Download most recent 10-Q
   - Download latest DEF 14A (proxy statement)
   - Note filing dates

3. **Read earnings materials**
   - Latest earnings transcript
   - Most recent investor presentation
   - Press releases from last 12 months

4. **Document basic facts**
   - Founding date and story
   - Headquarters location
   - Employee count
   - Products/services
   - Key customers

### Step 2: Business Model Analysis

1. **Map revenue streams**
   - What does the company sell?
   - How is it priced? (subscription, transaction, license, etc.)
   - Who pays?
   - What are typical deal sizes?

2. **Understand customer segments**
   - Enterprise vs. SMB vs. consumer
   - Industries served
   - Geographic distribution
   - Customer concentration (top 10 customers)

3. **Document go-to-market**
   - Direct sales vs. channel partners
   - Sales cycle length
   - Customer acquisition strategy
   - Distribution model

4. **Identify unit economics**
   - LTV/CAC if available
   - Gross margins
   - Net revenue retention
   - Payback periods

### Step 3: Management Research

**For each of 3-4 key executives:**

1. **Identify key leaders**
   - CEO (always required)
   - CFO (always required)
   - COO, CTO, or other C-suite (2 additional)

2. **Research each executive**
   - Find LinkedIn profile
   - Review DEF 14A for background
   - Search for press interviews
   - Note tenure at company

3. **Write 300-400 word bio including:**
   - Current role and responsibilities
   - Prior roles and companies (last 2-3 positions)
   - Key accomplishments and track record
   - Education and credentials
   - Years of experience in industry
   - Time at current company

4. **Assess governance**
   - Board composition and independence
   - Key board members and their backgrounds
   - Insider ownership percentage
   - Executive compensation structure

### Step 4: Competitive Intelligence

1. **Identify 5-10 competitors**
   - Direct competitors (same products/markets)
   - Indirect competitors (substitute solutions)
   - Emerging competitors (disruptors)
   - Check 10-K for company's own list of competitors

2. **Research each competitor**
   - Visit competitor website
   - Review their SEC filings (if public)
   - Note key products and positioning
   - Identify differentiators
   - Estimate market share (if data available)

3. **Create competitive framework**
   - Map on key dimensions (price, features, scale, etc.)
   - Identify company's competitive advantages
   - Note competitive vulnerabilities
   - Assess switching costs and network effects

4. **Document competitive insights**
   - Who are the market leaders?
   - Where does this company rank?
   - What are unique differentiators?
   - What are competitive threats?

### Step 5: Industry Analysis

1. **Define the industry**
   - Industry classification (NAICS/SIC)
   - Scope and boundaries
   - Related/adjacent industries

2. **Size the market**
   - Total addressable market (TAM)
   - Serviceable addressable market (SAM)
   - Serviceable obtainable market (SOM)
   - Current penetration rate

3. **Research growth drivers**
   - Historical market growth rate
   - Projected growth rate (next 3-5 years)
   - Key trends accelerating/decelerating growth
   - Technology changes impacting industry

4. **Understand industry structure**
   - Fragmented vs. consolidated
   - Barriers to entry
   - Supplier/buyer power
   - Threat of substitutes
   - Regulatory environment

### Step 6: Risk Assessment

Identify 8-12 risks across four categories. For each risk, write 50-100 words.

**Company-Specific Risks (4-6 risks):**
- Execution risk (can management deliver?)
- Customer concentration (top customers)
- Key person dependency
- Product/technology obsolescence
- Geographic concentration
- Integration risk (if recent M&A)

**Industry/Market Risks (3-4 risks):**
- Competitive intensity
- Regulatory changes
- Technology disruption
- Market saturation

**Financial Risks (2-3 risks):**
- Profitability timeline
- Funding requirements
- Debt levels and covenants
- Cash burn rate (if unprofitable)

**Macroeconomic Risks (2-3 risks):**
- Economic sensitivity (cyclical vs. defensive)
- Interest rate sensitivity
- Foreign exchange exposure
- Geopolitical factors

**For each risk:**
- Describe the risk clearly
- Quantify impact if possible
- Note likelihood/severity
- Identify mitigating factors

### Step 7: Synthesis and Writing

**Write document following this structure:**

1. **Company Overview** (800-1,200 words)
   - What does the company do? (plain English)
   - How do they make money? (business model)
   - Where do they operate? (geographic presence)
   - How large are they? (revenue, employees, customers)
   - Key metrics and scale indicators

2. **Company History** (800-1,200 words)
   - Founding story (who, when, why, where)
   - Timeline of major milestones
   - Strategic pivots or transformations
   - Key acquisitions
   - Recent developments (last 1-2 years)

3. **Management Team** (1,000-1,400 words)
   - 300-400 word bio for each of 3-4 executives
   - Board composition and governance
   - Insider ownership
   - Management track record assessment

4. **Products & Services** (700-1,000 words)
   - Detailed product portfolio
   - Key features and capabilities
   - Product differentiation
   - Target customers and use cases
   - Pricing models and typical deal sizes

5. **Customers & Go-to-Market** (500-700 words)
   - Customer segments and profiles
   - Distribution channels
   - Sales strategy and cycle
   - Key partnerships
   - Customer case studies

6. **Industry Overview** (800-1,200 words)
   - Industry definition and scope
   - Market size and structure
   - Growth rates (historical and projected)
   - Key trends and drivers
   - Regulatory environment
   - Industry dynamics

7. **Competitive Landscape** (700-1,000 words)
   - Analysis of 5-10 key competitors
   - Market positioning framework
   - Company's competitive advantages
   - Competitive vulnerabilities
   - Market share analysis

8. **Market Opportunity** (500-700 words)
   - TAM sizing and methodology
   - Market growth projections
   - Company's serviceable market
   - Market share opportunity
   - Penetration strategy

9. **Risk Assessment** (600-900 words)
   - Company-specific risks (4-6)
   - Industry/market risks (3-4)
   - Financial risks (2-3)
   - Macroeconomic risks (2-3)
   - Each risk: 50-100 word description

**Data Sources Section**
- List all sources used
- Include dates and URLs
- Organize by source type

---

## Quality Standards

### Content Depth
- Each section must meet minimum word count targets
- Analysis should be substantive, not just descriptive
- Use specific examples and quantitative data
- Cite sources throughout
- Maintain objectivity and balance

### Management Bios
- 300-400 words per executive for 3-4 key executives
- Must include: current role, prior experience, key accomplishments, education
- Provide enough detail to assess track record and capabilities

### Competitive Analysis
- Must analyze 5-10 specific competitors
- Include both direct and indirect competitors
- Assess relative positioning on key dimensions
- Identify company's competitive advantages and vulnerabilities
- Use specific data and examples

### Risk Assessment
- Must identify 8-12 distinct risks across all four categories
- Each risk needs 50-100 word description
- Quantify impact where possible
- Note mitigating factors
- Cover all four risk categories

### Writing Quality
- Professional, analytical tone
- Lead with key insights
- Use concrete examples and data
- Avoid generic statements
- Proper citations throughout

---

## Output Format

```
COMPANY RESEARCH REPORT: [Company Name]
Date: [Date]
Analyst: [Your name if applicable]

TABLE OF CONTENTS
1. Company Overview
2. Company History
3. Management Team
4. Products & Services
5. Customers & Go-to-Market
6. Industry Overview
7. Competitive Landscape
8. Market Opportunity (TAM)
9. Risk Assessment

======================================

1. COMPANY OVERVIEW (800-1,200 words)

[Content]

2. COMPANY HISTORY (800-1,200 words)

[Content]

3. MANAGEMENT TEAM (1,000-1,400 words)

[Name], [Title]
[300-400 word bio]

[Repeat for 3-4 key executives]

[Governance section]

4. PRODUCTS & SERVICES (700-1,000 words)

[Content]

5. CUSTOMERS & GO-TO-MARKET (500-700 words)

[Content]

6. INDUSTRY OVERVIEW (800-1,200 words)

[Content]

7. COMPETITIVE LANDSCAPE (700-1,000 words)

[Content]

8. MARKET OPPORTUNITY (500-700 words)

[Content]

9. RISK ASSESSMENT (600-900 words)

Company-Specific Risks:
[4-6 risks with descriptions]

Industry/Market Risks:
[3-4 risks with descriptions]

Financial Risks:
[2-3 risks with descriptions]

Macroeconomic Risks:
[2-3 risks with descriptions]

======================================

DATA SOURCES
[List all sources with dates and URLs]
```

---

## Success Criteria

A successful Task 1 completion should deliver:

1. Meet 6,000-8,000 word target (verify word count)
2. Include all 9 required sections with target word counts
3. Provide substantive analysis, not just description
4. Use specific examples and quantitative data
5. Cite all sources properly
6. Enable reader to understand:
   - What the company does and how it makes money
   - Quality and track record of management team
   - Company's competitive position
   - Market opportunity size
   - Key risks to consider

---

## File Naming Convention

Save the output as:

`[Company]_Research_Document_[Date].md`

Example: `Tesla_Research_Document_2024-10-27.md`

---

## Next Steps

After completing Task 1, the research document will be used:

- As standalone company analysis
- As input for Task 2 (Financial Modeling) - provides business context for projections
- As input for Task 4 (Chart Generation) - provides data for company/competitive charts
- As foundation for Task 5 (Report Assembly) - Company 101 sections copied verbatim
