# Task 5: Report Assembly - Detailed Workflow

This document provides step-by-step instructions for executing Task 5 (Report Assembly) of the initiating-coverage skill.

## Task Overview

**Purpose**: Write and assemble the comprehensive final DOCX report.

**Prerequisites**: ⚠️ Verify before starting - ALL PREVIOUS TASKS REQUIRED
- **Required**: Company research from Task 1
- **Required**: Financial model from Task 2
- **Required**: Valuation analysis from Task 3
- **Required**: Chart files from Task 4

**⚠️ CRITICAL: DO NOT START THIS TASK UNLESS ALL TASKS 1-4 ARE COMPLETE**

This is the final assembly task. It cannot be completed without all previous work products.

**IF ANY OF TASKS 1, 2, 3, OR 4 ARE NOT COMPLETE**: Stop immediately and inform the user which tasks need to be completed first. The specific requirements are:
- Task 1: Company research document (6-8K words)
- Task 2: Financial model with all 6 tabs
- Task 3: Valuation analysis with price target and recommendation
- Task 4: Charts zip file with 25-35 charts

Do not attempt to create placeholder content, substitute missing sections, or assemble an incomplete report. The report requires ALL inputs to be publication-ready.

**Output**: Comprehensive Equity Research Report (.docx)
- Length: 30-50 pages (MINIMUM 30)
- Word count: 10,000-15,000 words (MINIMUM 10,000)
- Charts: 25-35 embedded images
- Tables: 12-20 comprehensive tables

---

## 🔥 CRITICAL INSTRUCTION: SPARE NO TOKENS OR EFFORT

**THIS IS THE FINAL DELIVERABLE. GO ALL OUT. NO SHORTCUTS. NO ABBREVIATIONS.**

After completing 4 previous tasks, this final task assembles everything into publication-ready institutional research. **This must be PERFECT.**

### Absolute Requirements

**DO:**
- ✅ **Use ENTIRE token budget if needed** - This is what it's for
- ✅ **Write EVERY section in FULL** - Not summaries, not placeholders, FULL CONTENT
- ✅ **Include ALL 25-35 charts** - Embed every single chart from Task 4 throughout the document
- ✅ **Create ALL 12-20 tables** - Extract every financial table from Excel, don't skip any
- ✅ **Copy ALL 6-8K words from Task 1** - Use Company 101 content verbatim (40-50% of report)
- ✅ **Write 2,000-3,000 words on Projection Assumptions** - Product-by-product, region-by-region detail
- ✅ **Write 1,500-2,000 words on Scenario Analysis** - Specific Bull/Base/Bear parameters
- ✅ **Achieve 10,000-15,000 total words** - This is a MINIMUM, not a suggestion
- ✅ **Produce 30-50 pages minimum** - Text-dense with charts every 200-300 words
- ✅ **Professional institutional quality** - Indistinguishable from JPMorgan/Goldman Sachs

**NEVER:**
- ❌ "This section would include..." - WRITE THE ACTUAL SECTION
- ❌ "Charts would be inserted here..." - INSERT THE ACTUAL CHARTS
- ❌ "See financial model for details..." - EXTRACT AND WRITE THE DETAILS
- ❌ "For brevity, we'll summarize..." - NO SUMMARIZING, WRITE IN FULL
- ❌ Skip sections to conserve tokens - USE WHATEVER TOKENS ARE NEEDED
- ❌ Create abbreviated versions - EVERY SECTION MUST BE COMPLETE
- ❌ Reference external files instead of including content - INCLUDE EVERYTHING

### Quality Standard

**This report will be read by institutional investors making million-dollar decisions.**

It must be:
- **Complete**: Every section written in full with no placeholders
- **Comprehensive**: All data extracted and included, all charts embedded
- **Professional**: Proper formatting, citations, tables, charts throughout
- **Thorough**: Deep analysis with specific numbers, detailed assumptions, complete scenarios
- **Dense**: 60-80% page coverage with text and visuals on every page

**Creating the final work product of a 6-10 hour equity research process. Make it count.**

---

## Input Verification (CRITICAL)

**BEFORE STARTING - ALL TASKS MUST BE COMPLETE:**

### Task 1 Verification:
- [ ] Company research document exists? (6-8K words)
- [ ] Management bios complete? (300-400 words × 3-4 execs)
- [ ] Competitive analysis complete? (5-10 competitors)
- [ ] Risk assessment complete? (8-12 risks)

### Task 2 Verification:
- [ ] Financial model exists and can be opened?
- [ ] Model has projections (5 years)?
- [ ] Scenarios exist (Bull/Base/Bear)?
- [ ] Revenue by product table complete (20-30 rows)?
- [ ] Revenue by geography table complete (15-20 rows)?

### Task 3 Verification:
- [ ] Valuation analysis complete?
- [ ] Price target determined?
- [ ] Recommendation set? (BUY/HOLD/SELL)
- [ ] DCF analysis complete with sensitivity table?
- [ ] Comparable companies analysis complete with statistical summary?

### Task 4 Verification:
- [ ] 25-35 chart files exist?
- [ ] All 4 mandatory charts present?
  - [ ] Revenue by product (stacked area)
  - [ ] Revenue by geography (stacked bar)
  - [ ] DCF sensitivity (heatmap)
  - [ ] Valuation football field
- [ ] Chart files accessible and can be opened?
- [ ] Chart index created?

**IF ANY VERIFICATION FAILS**: Stop and complete missing task first.

---

## Report Specifications

### Length Requirements
- **Pages**: 30-50 (MINIMUM 30 pages)
- **Word Count**: 10,000-15,000 words (MINIMUM 10,000 words)
- **Charts**: 25-35 embedded PNG/JPG images
- **Tables**: 12-20 comprehensive financial tables
- **Density**: 60-80% page coverage

### Critical Sections with Word Counts

| Section | Minimum | Target | Critical? |
|---------|---------|--------|-----------|
| Investment Summary (Page 1) | 500 | 700 | |
| Investment Thesis | 800 | 1,200 | |
| Risk Factors | 600 | 900 | |
| Company Description | 800 | 1,200 | |
| Management Bios | 1,000 | 1,400 | |
| Products & Services | 700 | 1,000 | |
| **Projection Assumptions** | **2,000** | **3,000** | ⭐ YES |
| **Scenario Analysis** | **1,500** | **2,000** | ⭐ YES |
| Financial Analysis | 1,200 | 1,800 | |
| Valuation Methodology | 800 | 1,200 | |

**Total: 10,000-15,000 words**

---

## Report Structure

### Page 1: Investment Summary (CRITICAL PAGE)

**This is the most important page. Must have:**

1. **"INITIATING COVERAGE" header** (NOT "Company Update")
2. **Thesis-focused title** (e.g., "AI Platform Leader Positioned for 40% CAGR")
3. **Rating box** with:
   - Rating (BUY/OUTPERFORM/HOLD/UNDERPERFORM/SELL)
   - Current price
   - Target price
   - 52-week range
   - Market cap
   - Enterprise value
4. **Research analyst information** with credentials
5. **Stock price performance chart** (Figure 1)
6. **3-4 detailed investment bullets** with ■ character
   - Each bullet has **bold topic header** + 3-5 sentences
   - Lead with key numbers
7. **Financial summary table** (2-3 years historical + 2-3 years projected)
   - Years noted as "A" for actual, "E" for estimate

**Bullet Format Example:**
```
■ **Vertical SaaS leadership and regulatory moat should enable $50bn+ TAM by 2030.**
Deep domain expertise in healthcare IT, strong customer retention (95%+ net revenue retention),
and cross-sell capabilities have driven Acme Health's market expansion. With the healthcare IT
market expected to reach $50bn+ by 2030, Acme Health is well-positioned to capture share given
its regulatory moat and high switching costs. Management has indicated that 70% of current
revenue comes from enterprise hospital systems, suggesting strong product-market fit.
```

### Pages 2-5: Investment Thesis & Risks

**Investment Thesis (800-1,200 words)**
- 3-5 key thesis pillars
- Each pillar: 200-300 words
- Lead with key statistic
- Quantify financial impact
- Include timeline

**Risk Assessment (600-900 words)**
- 8-12 identified risks
- Organized by category:
  - Company-specific risks (4-6)
  - Industry/market risks (3-4)
  - Financial risks (2-3)
  - Macroeconomic risks (2-3)
- Each risk: 50-100 word description

### Pages 6-17: Company 101

**Company Description (800-1,200 words)**
- What the company does (plain English)
- Business model and monetization
- Geographic presence
- Scale metrics

**Company History (800-1,200 words)**
- Founding story
- Timeline of major milestones
- Strategic pivots
- Recent developments

**Management Team (1,000-1,400 words)**
- 300-400 word bio for each of 3-4 key executives
- Include: role, background, accomplishments, education
- Governance structure

**Products & Services (700-1,000 words)**
- Detailed product portfolio
- Features and differentiation
- Target customers
- Pricing models

**Customers & Go-to-Market (500-700 words)**
- Customer segments
- Distribution channels
- Sales strategy
- Key partnerships

**Industry Overview (800-1,200 words)**
- Industry definition and scope
- Market size and growth
- Key trends
- Regulatory environment

**Competitive Landscape (700-1,000 words)**
- 5-10 key competitors
- Market positioning
- Competitive advantages
- Market share analysis

**TAM Analysis (500-700 words)**
- Total addressable market sizing
- Market growth projections
- Company's serviceable market

### Pages 18-30: Financial Analysis

**Historical Financial Analysis (1,200-1,800 words)**
- Revenue trends and drivers
- Margin evolution
- Cash flow analysis
- Key metrics trajectory
- Historical context

**Projection Assumptions (2,000-3,000 words)** ⭐ CRITICAL

**MUST be extremely detailed. Structure:**

**A. Revenue by Product Assumptions (1,000-1,500 words)**

For EACH major product category:
```
[Product Category A] Revenue Assumptions

We project [Product A] revenue to grow from $XXM in 2024A to $XXM in 2029E,
representing a XX% CAGR. This growth is driven by:

1. [Driver 1 with specific quantification]
   - Specific metric: from XX to XX
   - Timeline: achieving YY by 2026E
   - Basis: [source or rationale]

2. [Driver 2 with specific quantification]
3. [Driver 3 with specific quantification]
[... 8-12 detailed points total for this product ...]

Specific assumptions by year:
- 2025E: XX% growth driven by [specific factors]
- 2026E: XX% growth as [specific factors]
- 2027-2029E: XX% CAGR as [longer-term factors]

Key risks to these assumptions include [specific risks].
```

**Repeat for EACH major product category.**

**B. Geographic Revenue Assumptions (500-800 words)**

For EACH major region:
```
[Region] Revenue Assumptions

We project [Region] revenue to grow XX% CAGR from 2024-2029E, reaching $XXM, driven by:

1. [Market dynamic with quantification]
2. [Distribution expansion with specifics]
3. [Competitive positioning]
[... 6-8 detailed points total for this region ...]
```

**Repeat for EACH major geographic region.**

**C. Other Key Assumptions (500-700 words)**
- Gross margin evolution (with specific drivers and bridge)
- Operating expense assumptions (R&D, S&M, G&A as % of revenue)
- Working capital assumptions (DSO, DIO, DPO with specific days)
- CapEx as % of sales (with justification)
- Tax rate assumptions

**Scenario Analysis (1,500-2,000 words)** ⭐ CRITICAL

**MUST have specific parameters for each scenario. Structure:**

**Bull Case (500-700 words)**
```
Bull Case: [Title describing key optimistic scenario]

Probability: XX%

Key Assumptions:
- Revenue CAGR (2024-2029E): XX% (vs. XX% base case)
- 2029E Revenue: $X,XXXm (vs. $X,XXXm base)
- 2029E EBITDA Margin: XX% (vs. XX% base)
- Key product growth: XX% CAGR (vs. XX% base)
- Geographic expansion: [specific milestones and timeline]
- Market share: XX% by 2029E (vs. XX% base)

Catalysts Required for Bull Case:
1. [Specific catalyst] - Expected timing: [date/quarter]
2. [Specific catalyst] - Expected timing: [date/quarter]
3. [Specific catalyst] - Expected timing: [date/quarter]

Detailed Rationale:
[200-300 words explaining what needs to happen for bull case to materialize.
Be specific about product launches, market conditions, competitive dynamics, etc.]

Valuation Implications:
- DCF Value: $XX per share (XX% upside from current)
- Trading Comps: XX.Xx EV/EBITDA implies $XX per share
- Bull Case Target: $XX per share
```

**Base Case (300-500 words)**
```
Base Case: [Title describing most likely scenario]

Probability: XX%

Key Assumptions:
[Similar structure to Bull Case with base assumptions]

Rationale:
[Explain why this is most likely scenario]

Valuation:
- DCF Value: $XX per share
- Trading Comps: $XX per share
- Base Case Target: $XX per share (weighted average)
```

**Bear Case (500-700 words)**
```
Bear Case: [Title describing downside scenario]

Probability: XX%

Key Assumptions:
[Similar structure with downside parameters]

Downside Triggers:
1. [Specific risk event] - Likelihood: [%]
2. [Specific risk event] - Likelihood: [%]
3. [Specific risk event] - Likelihood: [%]

Rationale:
[200-300 words on what would cause bear case]

Valuation Implications:
- DCF Value: $XX per share (XX% downside from current)
- Trading Comps: $XX per share
- Bear Case Target: $XX per share
```

**Scenario Comparison (200-300 words)**
- Comprehensive comparison table with key metrics
- Analysis of probability-weighted outcomes
- Risk/reward assessment
- Path dependency discussion

**Growth Drivers (800-1,200 words)**
- 3-5 key growth drivers
- Each quantified with specific opportunity size
- Timeline and milestones
- Supporting data from model

### Pages 31-40: Valuation Analysis

**Valuation Methodology (800-1,200 words)**

**DCF Analysis (300-400 words)**
- Methodology explanation
- Key assumptions:
  - WACC: X.X% (calculation breakdown)
  - Terminal growth: X.X% (rationale)
  - Terminal margin: XX% (justification)
- Sensitivity analysis discussion
- DCF value: $XX per share

**Comparable Companies (300-400 words)**
- Peer selection rationale (why these 5-10 companies)
- Statistical summary (max/75th/median/25th/min)
- Multiple selection (why EV/EBITDA vs. EV/Revenue vs. P/E)
- Premium/discount justification (why target deserves premium/discount)
- Comparable companies value: $XX per share

**Precedent Transactions (200-300 words, if applicable)**
- Transaction relevance
- Control premium analysis
- Precedent transactions value: $XX per share

**Valuation Reconciliation (200-300 words)**
- Weighting rationale (e.g., DCF 50%, Comps 40%, Precedent 10%)
- Weighted average calculation
- Valuation range (low/base/high)
- Final price target: $XX

**Price Target & Recommendation (300-500 words)**
- Final recommendation (BUY/OUTPERFORM/HOLD/UNDERPERFORM/SELL)
- Price target: $XX (XX% upside from current $XX)
- Time horizon: 12 months
- Key catalysts (3-5 with specific timeframes)
- Key risks to price target (3-5 with impact quantification)

### Pages 41-50: Appendices

**Data Sources & References**
- All sources listed with dates
- Organized by category:
  - SEC Filings (with EDGAR links)
  - Earnings Calls (with transcript links)
  - Company Materials
  - Industry Reports
  - News Articles
- **ALL URLs must be clickable hyperlinks**

**Detailed Financial Model Assumptions**
- Comprehensive assumptions detail
- Calculation methodologies
- Data sources for historical figures

**Additional Supporting Tables**
- Extended financial projections
- Detailed comparable companies data
- Sensitivity analyses

---

## Report Assembly Philosophy

**CRITICAL PRINCIPLE 1**: A good equity research report is **text-dense with lots of illustrating images**.

**Target density**: 60-80% page coverage
- Every page should have BOTH text AND visuals
- Charts should be interspersed throughout text, not grouped
- Average 1 chart per page minimum (30-50 pages = 25-35+ charts)
- Tables should break up large text blocks

**CRITICAL PRINCIPLE 2**: Use Claude's DOCX and XLSX skills to programmatically create the report.

**REQUIRED TOOLS** (Claude has built-in skills for these):
- **DOCX skill** - To create and manipulate Word documents
  - Read Task 1 .md file → Convert to Word formatting
  - Insert images from Task 4 chart files
  - Create tables
  - Format text, headers, footers, page numbers
  - Add hyperlinks
- **XLSX skill** - To read data from Excel files
  - Extract tables from Task 2 financial model
  - Read Task 3 valuation tabs
  - Pull historical financials from Task 1
- **Direct file operations** - Work with actual files
  - Read: `[Company]_Research_Document_[Date].md`
  - Read: `[Company]_Financial_Model_[Date].xlsx`
  - Read: `chart_01.png`, `chart_02.png`, etc.
  - Write: `[Company]_Initiation_Report_[Date].docx`

**DO NOT**: Manually copy/paste or describe what should be done
**DO**: Use Claude's DOCX and XLSX skills to open files, extract data, and create the DOCX report

**Content Reuse Strategy**:
- **Task 1 content (40-50% of report)**: Read .md file → Convert to Word format → Add charts
- **Task 2/3 data (30-40% of report)**: Read .xlsx file → Extract tables → Write interpretation
- **Original writing (10-20% of report)**: Investment thesis, projection assumptions, scenario analysis

**This approach**:
- Maximizes efficiency (no rewriting 6-8K words that are already good)
- Maintains quality (Task 1 content is substantive, professional analysis)
- Focuses effort on value-add (quantitative interpretation and investment thesis)
- Uses actual files programmatically (not manual work)

---

## Step-by-Step Report Assembly Workflow

### Step 1: Organize All Inputs and Verify Files

**Verify all input files exist:**

Use Claude's file operations to check:
- `[Company]_Research_Document_[Date].md` (Task 1)
- `[Company]_Historical_Financials_[Date].xlsx` (Task 1)
- `[Company]_Financial_Model_[Date].xlsx` (Task 2 with Task 3 tabs)
- `[Company]_Valuation_Analysis_[Date].md` (Task 3)
- `[Company]_Charts_[Date].zip` (Task 4) - **Extract this first**

**Step 1a: Extract Charts from Zip File**

Before proceeding, extract all chart files from the Task 4 zip:
- Locate `[Company]_Charts_[Date].zip`
- Extract all contents to a working directory (e.g., `task4_charts/`)
- Verify 25-35 PNG files were extracted
- Verify chart_index.txt is present

**Expected folder structure after extraction:**
```
[Company]_Report_Working/
├── [Company]_Research_Document_[Date].md
├── [Company]_Historical_Financials_[Date].xlsx
├── [Company]_Financial_Model_[Date].xlsx (includes Task 3 valuation tabs)
│   ├── [Task 2 tabs: Revenue Model, Income Statement, Scenarios, etc.]
│   └── [Task 3 tabs: DCF, Sensitivity, Comps, Valuation Summary]
├── [Company]_Valuation_Analysis_[Date].md
├── [Company]_Charts_[Date].zip
├── task4_charts/ (extracted from zip)
│   ├── chart_01_stock_price.png
│   ├── chart_02_revenue_growth.png
│   ├── chart_03_revenue_by_product.png ⭐
│   ├── chart_04_revenue_by_geography.png ⭐
│   ├── ... (21-31 more charts)
│   ├── chart_28_dcf_sensitivity.png ⭐
│   ├── chart_32_valuation_football_field.png ⭐
│   └── chart_index.txt
└── sources_and_urls.txt
```

**Open and inspect files using Claude skills:**

1. **Read Task 1 markdown file** - Use Read tool to view content
2. **Open Task 2/3 Excel file** - Use XLSX skill to inspect tabs:
   - Verify required tabs exist: Revenue Model, Income Statement, Scenarios, DCF, Sensitivity Analysis, Comparable Companies
3. **Read Task 3 markdown file** - Use Read tool to view valuation analysis
4. **Check chart files** - Verify all 25-35 PNG files present

**Note**: Task 2's financial model file now contains both the original modeling tabs (from Task 2) AND the valuation tabs (added by Task 3). This single Excel file contains all quantitative data needed for report assembly.

### Step 2: Extract Tables from Excel Using XLSX Skill

**Use Claude's XLSX skill to extract data from Excel files:**

#### Table 1: Page 1 Summary Financials

Use XLSX skill to:
1. Open `[Company]_Financial_Model_[Date].xlsx`
2. Read from `Income Statement` tab
3. Extract key rows: Revenue, Gross Profit, EBITDA, Net Income, EPS, FCF
4. Extract years: 2022A, 2023A, 2024A, 2025E, 2026E, 2027E
5. Create summary table with growth rates and margins

#### Table 2: Full Income Statement (40-50 line items)

Use XLSX skill to:
1. Open `[Company]_Financial_Model_[Date].xlsx`
2. Read entire `Income Statement` tab
3. Extract all line items (40-50 rows)
4. Extract columns for historical (2020A-2024A) + projected years (2025E-2029E)
5. Include all margins and growth rates

#### Table 3: Revenue by Product (20-30 rows)

Use XLSX skill to:
1. Open `[Company]_Financial_Model_[Date].xlsx`
2. Read from `Revenue Model` tab
3. Navigate to product section (typically starts ~row 5)
4. Extract 20-30 rows showing each product category
5. Include columns: Product name, historical years, projected years, % of Total, YoY Growth

#### Table 4: Revenue by Geography (15-20 rows)

Use XLSX skill to:
1. Open `[Company]_Financial_Model_[Date].xlsx`
2. Read from `Revenue Model` tab
3. Navigate to geography section (typically starts ~row 40)
4. Extract 15-20 rows showing each geographic region
5. Include columns: Region, historical years, projected years, % of Total, YoY Growth

#### Table 5: Comparable Companies
**Extract from:** Task 3 valuation tabs in Task 2's financial model (`Comparable Companies` tab)

Use XLSX skill to:
1. Open `[Company]_Financial_Model_[Date].xlsx`
2. Read from `Comparable Companies` tab (added by Task 3)
3. Extract full table with company names as row headers
4. **CRITICAL**: Verify statistical summary rows are present at bottom:
   - Maximum
   - 75th Percentile
   - Median
   - 25th Percentile
   - Minimum
5. If statistical summary is missing, report ERROR

**Expected format:**
```
Company      Ticker  Mkt Cap  EV/Rev  EV/Rev  EV/EBITDA  EV/EBITDA  P/E   Rev     EBITDA
                     ($B)     LTM     NTM     LTM        NTM        NTM   Growth  Margin
[5-10 peers plus target, then statistical summary]
```

#### Additional Tables (7-15 more)
**Extract from Task 2 financial model (with Task 3 tabs):**

Use XLSX skill to extract these tables:

**DCF Assumptions Table** (Task 3 `DCF` tab)
- Open `[Company]_Financial_Model_[Date].xlsx`
- Read from DCF tab
- Extract columns A-C (Assumption, Value, Source)
- Extract first 20 rows

**DCF Sensitivity Matrix** (Task 3 `Sensitivity Analysis` tab)
- Read from Sensitivity Analysis tab
- Extract full sensitivity matrix
- WACC values as row headers
- Terminal growth rates as column headers

**Scenario Comparison Table** (Task 2 `Scenarios` tab)
- Read from Scenarios tab
- Extract full scenario table
- Metrics as row headers (Revenue, EBITDA, Margins, etc.)
- Columns: Bull, Base, Bear

**Other supporting tables to extract:**
- Cash flow statement
- Balance sheet highlights
- Key metrics dashboard
- Margin bridge
- Working capital schedule
- TAM sizing table
- Market share table

**Create all 12-20 tables with proper formatting.**

### Step 3: Write Quantitative Sections

These sections interpret the financial model.

**Write in this order:**

#### A. Financial Analysis (1,200-1,800 words)
- Analyze historical performance from model
- Discuss trends in revenue, margins, cash flow
- Reference specific charts and tables
- Lead with numbers

#### B. Projection Assumptions (2,000-3,000 words) ⭐ CRITICAL
- Follow detailed structure from Report Structure section above
- Must be product-by-product (8-12 points per product)
- Must be region-by-region (6-8 points per region)
- Must include margin, opex, capex, working capital assumptions
- **This section separates amateur from professional analysis**

#### C. Scenario Analysis (1,500-2,000 words) ⭐ CRITICAL
- Follow detailed structure from Report Structure section above
- Bull case: specific parameters, catalysts, probability, valuation
- Base case: most likely scenario with rationale
- Bear case: downside triggers and parameters
- Comparison table and analysis
- **Must have specific quantified parameters for each scenario**

#### D. Growth Drivers (800-1,200 words)
- 3-5 key drivers with quantified opportunities
- Timeline and milestones
- Evidence from model

#### E. Valuation Methodology (800-1,200 words)
- DCF explanation with assumptions
- Comparables rationale
- Precedent transactions (if applicable)
- Reconciliation and weighting
- Price target derivation

### Step 4: Write Synthesis Sections

**Write in this order:**

#### A. Investment Thesis (800-1,200 words)
- 3-5 key pillars
- Each pillar: 200-300 words
- Lead with key statistic
- Quantify financial impact
- Include timeline

#### B. Risk Assessment (600-900 words)
- Pull from Task 1 research document
- Organize into 4 categories
- 8-12 risks total
- Each risk: 50-100 words

#### C. Price Target & Recommendation (300-500 words)
- Final recommendation
- Price target with upside %
- Key catalysts with timeframes
- Key risks to target

#### D. Investment Summary (500-700 words) - WRITE LAST
- Page 1 content
- 3-4 detailed bullets with bold headers
- Complete synthesis of all findings
- **Write this section LAST after full analysis complete**

### Step 5: Integrate Company Content from Task 1

**CRITICAL INSTRUCTION**: Use Task 1 research document almost verbatim. DO NOT rewrite.

**The company research from Task 1 (6-8K words) is already professional, substantive analysis. Objective:**
1. **Reformat for Word** - Convert markdown to DOCX formatting
2. **Insert charts inline** - Add relevant charts from Task 4 throughout the text
3. **Minor style adjustments** - Ensure consistent formatting with rest of report

**Extract these sections from Task 1 research document:**
- Company description (800-1,200 words) → **Use verbatim, insert company overview charts**
- Company history (800-1,200 words) → **Use verbatim, insert timeline chart**
- Management bios (1,000-1,400 words) → **Use verbatim, insert org chart if available**
- Products & services (700-1,000 words) → **Use verbatim, insert product portfolio charts**
- Customers & GTM (500-700 words) → **Use verbatim, insert customer segmentation charts**
- Industry overview (800-1,200 words) → **Use verbatim, insert market size evolution charts**
- Competitive landscape (700-1,000 words) → **Use verbatim, insert competitive positioning charts**
- TAM analysis (500-700 words) → **Use verbatim, insert TAM sizing charts**
- Risk assessment (600-900 words) → **Use verbatim, format as Investment Thesis & Risks section**

**Chart Integration Strategy:**
- Every 200-300 words of text → Insert 1 chart
- Company 101 section (pages 6-17) should have 8-12 charts interspersed
- Place charts immediately after the paragraph that discusses the topic
- **Result**: Dense, visually rich pages (60-80% coverage)

### Step 6: Assemble DOCX Report

**CRITICAL**: Create actual DOCX file, NOT markdown.

**Assembly Order (Most Efficient):**

#### Phase A: Create Structure & Add Page 1
1. Create DOCX document
2. Set up professional styling (fonts, headers, footers)
3. Create Page 1 - Investment Summary (write this LAST after all analysis complete)
4. Add Table of Contents placeholder

#### Phase B: Copy Task 1 Content + Insert Charts
**This is 40-50% of the report - mostly copy/paste + chart insertion**

Use Claude's DOCX skill to:

1. **Initialize new DOCX document**
   - Create new Word document
   - Set professional styling (fonts, margins)

2. **Read Task 1 markdown file**
   - Use Read tool: `[Company]_Research_Document_[Date].md`
   - Identify sections by markdown headers (## Section Title)

3. **Extract and convert each section from Task 1 to Word format:**

**SECTION 1: Investment Thesis & Risks**
- Add heading: 'Investment Thesis & Risks' (level 1)
- Extract 'Risk Assessment' section from Task 1 markdown
- Convert markdown formatting to Word formatting (remove ##, **, etc.)
- Add paragraphs to Word document (split by blank lines)
- Add new 'Investment Thesis' heading (level 2)
- Write new investment thesis content (800-1,200 words based on all analysis)

**SECTION 2: Company 101 (Pages 6-17)**
Copy each section from Task 1 verbatim with formatting conversion:

- **Company Overview**
  - Add heading: 'Company Overview' (level 1)
  - Extract 'Company Overview' section from Task 1
  - Convert to Word paragraphs
  - Insert chart: `task4_charts/chart_05_company_overview.png` (6 inches wide)

- **Company History**
  - Add heading: 'Company History' (level 1)
  - Extract 'Company History' section from Task 1
  - Convert to Word paragraphs
  - Insert chart: `task4_charts/chart_06_company_timeline.png` (6 inches wide)

- **Management Team**
  - Add heading: 'Management Team' (level 1)
  - Extract 'Management Team' section from Task 1
  - Convert to Word paragraphs
  - Insert chart: `task4_charts/chart_07_org_structure.png` (5 inches wide)

- **Products & Services**
  - Add heading: 'Products & Services' (level 1)
  - Extract 'Products & Services' section from Task 1
  - Add first paragraph
  - Insert chart: `task4_charts/chart_08_product_portfolio.png` (6 inches wide)
  - Add remaining paragraphs

- **Customers & Go-to-Market**
  - Add heading: 'Customers & Go-to-Market' (level 1)
  - Extract section from Task 1
  - Convert to Word paragraphs
  - Insert chart: `task4_charts/chart_09_customer_segments.png` (6 inches wide)

- **Industry Overview**
  - Add heading: 'Industry Overview' (level 1)
  - Extract section from Task 1
  - Add first paragraph
  - Insert chart: `task4_charts/chart_10_market_size_evolution.png` (6 inches wide)
  - Add remaining paragraphs
  - Insert chart: `task4_charts/chart_11_industry_trends.png` (6 inches wide)

- **Competitive Landscape**
  - Add heading: 'Competitive Landscape' (level 1)
  - Extract section from Task 1
  - Add first paragraph
  - Insert chart: `task4_charts/chart_16_competitive_positioning.png` (6 inches wide)
  - Add remaining paragraphs
  - Insert chart: `task4_charts/chart_17_market_share.png` (5 inches wide)

- **Market Opportunity**
  - Add heading: 'Market Opportunity' (level 1)
  - Extract 'Market Opportunity' section from Task 1
  - Convert to Word paragraphs
  - Insert chart: `task4_charts/chart_15_TAM_sizing.png` (6 inches wide)

**Result after Phase B**: Pages 6-17 complete (~12 pages, 6-8K words, 8-12 charts embedded)

**Key Point**: Use DOCX skill to READ from Task 1's .md file and INSERT actual image files. No manual copy/paste required.

#### Phase C: Add Financial Analysis with Data from Task 2
**This requires NEW WRITING interpreting quantitative data**

Use Claude's DOCX and XLSX skills to:

**SECTION 3: Financial Analysis (Pages 18-30)**

1. **Add section heading: 'Financial Analysis' (level 1)**

2. **Historical Financial Analysis (1,200-1,800 words) - NEW WRITING**
   - Add heading: 'Historical Performance' (level 2)
   - Use XLSX skill to open `[Company]_Financial_Model_[Date].xlsx`
   - Read `Income Statement` tab to extract historical data
   - Read `Revenue Model` tab to extract revenue trends
   - Calculate key metrics (e.g., Revenue CAGR from 2020-2024)
   - Write analytical paragraphs interpreting the trends (1,200-1,800 words)
   - Lead with specific numbers: "Revenue grew from $XXM in 2020 to $XXM in 2024, representing a XX% CAGR. This growth was driven by..."
   - Insert chart: `task4_charts/chart_02_revenue_growth_trajectory.png` (6 inches wide)

3. **Create Table: Full Income Statement**
   - Add heading: 'Historical Income Statement' (level 3)
   - Use XLSX skill to extract entire Income Statement tab (40-50 rows)
   - Create Word table with all columns (historical years 2020A-2024A + projected 2025E-2029E)
   - Include all line items: Revenue, COGS, Gross Profit, Operating Expenses, EBITDA, Net Income, etc.

4. **Add mandatory charts and tables for Revenue breakdown:**
   - Insert chart: `task4_charts/chart_03_revenue_by_product.png` (6.5 inches wide) ⭐ MANDATORY
   - **Create Table: Revenue by Product (20-30 rows)**
     - Use XLSX skill to extract from Revenue Model tab (product section, typically rows 5-35)
     - Create Word table showing each product category with historical and projected years
     - Include columns: Product name, historical years, projected years, % of Total, YoY Growth

   - Insert chart: `task4_charts/chart_04_revenue_by_geography.png` (6.5 inches wide) ⭐ MANDATORY
   - **Create Table: Revenue by Geography (15-20 rows)**
     - Use XLSX skill to extract from Revenue Model tab (geography section, typically rows 40-60)
     - Create Word table showing each geographic region with historical and projected years

5. **Add additional financial charts:**
   - Insert chart: `task4_charts/chart_10_gross_margin_evolution.png` (6 inches wide)
   - Insert chart: `task4_charts/chart_11_ebitda_margin_progression.png` (6 inches wide)
   - Insert chart: `task4_charts/chart_12_free_cash_flow_trend.png` (6 inches wide)

6. **Projection Assumptions (2,000-3,000 words) ⭐ CRITICAL - NEW WRITING**
   - Add heading: 'Projection Assumptions' (level 2)
   - Use XLSX skill to read Scenarios tab to inform assumptions
   - Use XLSX skill to read Revenue Model tab for specific product/geography projections
   - Add heading: 'Revenue Assumptions by Product' (level 3)
   - Write detailed product-by-product assumptions (8-12 points per major product)
   - Write detailed region-by-region assumptions (6-8 points per major region)
   - Include margin, opex, capex, working capital assumptions
   - **Total: 2,000-3,000 words of specific, quantified assumptions**

7. **Scenario Analysis (1,500-2,000 words) ⭐ CRITICAL - NEW WRITING**
   - Add heading: 'Scenario Analysis' (level 2)
   - Use XLSX skill to extract scenario data from Scenarios tab
   - Extract Bull/Base/Bear parameters for key metrics (2029E Revenue, EBITDA Margin, etc.)
   - Write Bull Case (500-700 words): specific parameters, catalysts, probability, valuation
   - Write Base Case (300-500 words): most likely scenario with rationale
   - Write Bear Case (500-700 words): downside triggers, parameters, probability, valuation
   - Write Scenario Comparison (200-300 words)
   - Insert chart: `task4_charts/chart_14_scenario_comparison.png` (6 inches wide)
   - **Create Table: Scenario Comparison**
     - Use XLSX skill to extract from Scenarios tab
     - Create Word table with Bull/Base/Bear columns and key metrics as rows

8. **Growth Drivers (800-1,200 words) - NEW WRITING**
   - Add heading: 'Key Growth Drivers' (level 2)
   - Write 3-5 key drivers with specific quantified opportunities
   - Include timelines and milestones
   - Reference specific data from financial model

**Result after Phase C**: Pages 18-30 complete (~13 pages, 5-7K words, 7-8 charts, 6-8 tables)

**Key Point**: Use XLSX skill to READ data from Task 2's Excel file, use the data to inform NEW analytical writing, and use DOCX skill to create Word tables from Excel data.

#### Phase D: Add Valuation Analysis from Task 3
**Mix of copying Task 3 analysis + inserting data from Excel**

Use Claude's DOCX and XLSX skills to:

**SECTION 4: Valuation Analysis (Pages 31-40)**

1. **Add section heading: 'Valuation Analysis' (level 1)**

2. **Read Task 3 markdown file**
   - Use Read tool: `[Company]_Valuation_Analysis_[Date].md`
   - Identify sections by markdown headers: DCF Analysis, Comparable Companies, Price Target

3. **DCF Analysis section**
   - Add heading: 'DCF Analysis' (level 2)
   - Extract 'DCF Analysis' section from Task 3 markdown
   - Convert markdown to Word paragraphs
   - Insert chart: `task4_charts/chart_28_dcf_sensitivity_heatmap.png` (6 inches wide) ⭐ MANDATORY

   - **Create Table: DCF Key Assumptions**
     - Add heading: 'DCF Key Assumptions' (level 3)
     - Use XLSX skill to open `[Company]_Financial_Model_[Date].xlsx`
     - Read DCF tab (columns A-C, first 20 rows: Assumption, Value, Source)
     - Create Word table from extracted data

   - **Create Table: DCF Sensitivity Matrix**
     - Use XLSX skill to read Sensitivity Analysis tab
     - Extract full sensitivity matrix (WACC values as rows, terminal growth as columns)
     - Create Word table showing valuation at different parameter combinations

   - Insert chart: `task4_charts/chart_29_dcf_waterfall.png` (6 inches wide)

4. **Comparable Companies section**
   - Add heading: 'Comparable Companies Analysis' (level 2)
   - Extract 'Comparable Companies' section from Task 3 markdown
   - Convert markdown to Word paragraphs

   - **Create Table: Comparable Companies ⭐ CRITICAL**
     - Add heading: 'Comparable Companies' (level 3)
     - Use XLSX skill to read Comparable Companies tab
     - Extract full table including:
       - 5-10 peer companies plus target company
       - Statistical summary rows (Maximum, 75th Percentile, Median, 25th Percentile, Minimum)
     - Create Word table with all columns: Ticker, Market Cap, EV/Revenue (LTM & NTM), EV/EBITDA (LTM & NTM), P/E (NTM), Revenue Growth, EBITDA Margin
     - **Verify statistical summary is included in table**

   - Insert chart: `task4_charts/chart_31_peer_multiples_comparison.png` (6 inches wide)

5. **Valuation Summary**
   - Insert chart: `task4_charts/chart_32_valuation_football_field.png` (6.5 inches wide) ⭐ MANDATORY

   - **Create Table: Valuation Summary**
     - Use XLSX skill to read Valuation Summary tab
     - Extract valuation methods (DCF, Comps, Precedent Transactions if applicable)
     - Create Word table showing: Method, Low Case, Base Case, High Case, Weight, Weighted Value

6. **Price Target & Recommendation**
   - Add heading: 'Price Target and Recommendation' (level 2)
   - Extract 'Price Target' section from Task 3 markdown
   - Convert markdown to Word paragraphs
   - Should include: Final recommendation (BUY/HOLD/SELL), price target with % upside, key catalysts, key risks

**Result after Phase D**: Pages 31-40 complete (~10 pages, 3-4K words, 5-6 charts, 4-5 tables)

**Key Point**: Use Read tool for Task 3's .md file to get written analysis, and use XLSX skill to READ from Task 3's Excel tabs (which were added to Task 2's model file) to create quantitative tables.

#### Phase E: Add Appendices & Finalize

Use Claude's DOCX skill to:

**SECTION 5: Appendices (Pages 41-50)**

1. **Data Sources & References**
   - Add heading: 'Data Sources & References' (level 1)
   - List all sources used throughout the report
   - Organize by category:
     - SEC Filings (10-K, 10-Q, DEF 14A, 8-K with EDGAR links)
     - Earnings Calls (with transcript links)
     - Company Materials (investor presentations, press releases)
     - Industry Reports (Gartner, Forrester, etc.)
     - News Articles
   - **CRITICAL**: All URLs must be clickable hyperlinks (not plain text)
   - Include dates for all sources

2. **Additional Tables**
   - Add heading: 'Additional Tables' (level 1)
   - Add extended financial projections
   - Add detailed assumptions tables
   - Add any supporting tables that didn't fit in main sections

#### Phase F: Write Page 1 Investment Summary
**NOW write Page 1 - after all analysis complete**
- INITIATING COVERAGE header
- Rating box
- 3-4 detailed bullets synthesizing entire report
- Financial summary table
- Stock price chart

#### Phase G: Add Table of Contents & Page Numbers
- Auto-generate TOC
- Add page numbers to all pages

**Key formatting requirements:**
- Professional fonts (Calibri, Arial, or similar)
- Proper headers and footers with page numbers
- Section breaks between major sections
- Embed all 25-35 charts inline throughout text
- Insert all 12-20 tables inline with text
- **All URLs as clickable hyperlinks** (NOT plain text)
- **60-80% page density** - Every page has text AND visuals

**Visual Density Strategy:**
```
Good page layout example:
┌─────────────────────────────┐
│ Section Header              │
│ Text paragraph (200 words)  │
│ [Chart embedded]            │
│ Text paragraph (200 words)  │
│ [Table embedded]            │
│ Text paragraph (200 words)  │
│ [Chart embedded]            │
└─────────────────────────────┘

BAD - Avoid:
- Full page with only one chart
- Multiple pages of pure text
- Charts grouped at end of sections
```

**Result**: 30-50 page report that is text-dense with illustrating images throughout

---

## File Operations Summary

**Throughout the entire assembly process, use Claude's DOCX and XLSX skills with actual file operations:**

**Reading Input Files:**
- ✓ Use Read tool: `[Company]_Research_Document_[Date].md` - Read Task 1 research
- ✓ Use XLSX skill: Open `[Company]_Financial_Model_[Date].xlsx` and read tabs - Extract tables from Task 2/3
- ✓ Use Read tool: `[Company]_Valuation_Analysis_[Date].md` - Read Task 3 analysis
- ✓ Use DOCX skill: Insert images from `task4_charts/chart_XX.png` files

**Writing Output File:**
- ✓ Use DOCX skill: Create new Word document
- ✓ Use DOCX skill: Add paragraphs (text from input .md files)
- ✓ Use DOCX skill: Create tables (data from Excel files read via XLSX skill)
- ✓ Use DOCX skill: Insert images (chart .png files)
- ✓ Use DOCX skill: Save final file as `[Company]_Initiation_Report_[Date].docx`

**Do NOT manually copy/paste. Use Claude's built-in skills to:**
1. Read from .md files (Task 1, Task 3) using Read tool
2. Read from .xlsx files (Task 2 with Task 3 tabs) using XLSX skill
3. Read from .png files (Task 4) as image files
4. Write to .docx file (Task 5 output) using DOCX skill

This approach is efficient, reproducible, and ensures all data flows correctly from source files to final report.

### Step 7: Quality Check

**Run comprehensive verification:**

```
═══════════════════════════════════════════════════════════
REPORT QUALITY CHECKLIST
═══════════════════════════════════════════════════════════

LENGTH REQUIREMENTS:
- [ ] Report is 30-50 pages (count: ____ pages)
- [ ] Word count is 10,000-15,000 (count: ____ words)
- [ ] 25-35 charts embedded (count: ____ charts)
- [ ] 12-20 tables included (count: ____ tables)

PAGE 1 FORMAT:
- [ ] "INITIATING COVERAGE" header present
- [ ] Thesis-focused title (not generic)
- [ ] Rating box complete with all elements
- [ ] Stock price chart (Figure 1) embedded
- [ ] 3-4 detailed bullets with ■ character
- [ ] Each bullet has **bold header** + 3-5 sentences
- [ ] Financial summary table included
- [ ] Years noted as "A" (actual) and "E" (estimate)

SECTION WORD COUNTS:
- [ ] Investment Thesis: 800-1,200 words ✓
- [ ] Risk Assessment: 600-900 words ✓
- [ ] Company Description: 800-1,200 words ✓
- [ ] Management Bios: 1,000-1,400 words (300-400 per exec for 3-4 execs) ✓
- [ ] Products & Services: 700-1,000 words ✓
- [ ] Financial Analysis: 1,200-1,800 words ✓
- [ ] **Projection Assumptions: 2,000-3,000 words ✓** ⭐ CRITICAL
- [ ] **Scenario Analysis: 1,500-2,000 words ✓** ⭐ CRITICAL
- [ ] Growth Drivers: 800-1,200 words ✓
- [ ] Valuation Methodology: 800-1,200 words ✓

MANDATORY CHARTS (4 TOTAL):
- [ ] Revenue by Product (stacked area) embedded ⭐
- [ ] Revenue by Geography (stacked bar) embedded ⭐
- [ ] DCF Sensitivity (heatmap) embedded ⭐
- [ ] Valuation Football Field embedded ⭐

MANDATORY TABLES:
- [ ] Page 1 financial summary table
- [ ] Full income statement (40-50 line items)
- [ ] Revenue by product table (20-30 rows)
- [ ] Revenue by geography table (15-20 rows)
- [ ] Comparable companies table with statistical summary ⭐
- [ ] DCF assumptions table
- [ ] Scenario comparison table
- [ ] Additional 5-13 tables

CITATIONS & HYPERLINKS:
- [ ] All figures have source lines
- [ ] All tables have source lines
- [ ] All URLs are clickable hyperlinks (NOT plain text)
- [ ] Test 5-10 random hyperlinks to verify they work
- [ ] Data Sources & References page included
- [ ] All sources have dates

DATA ACCURACY:
- [ ] All numbers match financial model exactly
- [ ] Revenue figures consistent across all tables/text
- [ ] Price target matches valuation analysis
- [ ] All growth rates calculated correctly
- [ ] All percentages sum to 100% where applicable

CONTENT REUSE (CRITICAL):
- [ ] Task 1 content used almost verbatim (not rewritten)
- [ ] Company 101 sections (pages 6-17) copied from Task 1 with only formatting changes
- [ ] Writing effort focused on quantitative sections (financial analysis, projections, scenarios)

VISUAL DENSITY (CRITICAL):
- [ ] Every page has BOTH text AND visuals (not pure text pages)
- [ ] Charts interspersed throughout (not grouped at end)
- [ ] Average 1+ chart per page (30-50 pages = 25-35+ charts)
- [ ] Charts appear every 200-300 words of text
- [ ] 60-80% page density achieved across entire report

FORMATTING:
- [ ] No markdown syntax visible (no #, ##, **, etc.)
- [ ] Professional fonts throughout
- [ ] Headers and footers present
- [ ] Page numbers present
- [ ] Section breaks appropriate
- [ ] Charts embedded (not just file paths)
- [ ] Tables formatted professionally

WRITING QUALITY:
- [ ] Lead with numbers (not generic statements)
- [ ] Use "vs." not "versus"
- [ ] Quantify everything
- [ ] Professional tone throughout
- [ ] No typos or grammatical errors
- [ ] Specific examples (not vague statements)

═══════════════════════════════════════════════════════════
FINAL VERIFICATION
═══════════════════════════════════════════════════════════

IF ALL ITEMS CHECKED: ✓ READY FOR DELIVERY

IF ANY ITEMS UNCHECKED: ✗ FIX BEFORE DELIVERY

═══════════════════════════════════════════════════════════
```

**IF ANY ITEM FAILS, DO NOT DELIVER. Fix before proceeding.**

---

## Writing Style Guidelines

### Lead with Numbers (CRITICAL)

✓ **CORRECT**: "Revenue increased 150% YoY to $250M in Q4 2024, driven by..."
✗ **INCORRECT**: "The company saw strong revenue growth this quarter..."

✓ **CORRECT**: "EBITDA margin expanded 500bps to 30% vs. 25% in FY2023"
✗ **INCORRECT**: "EBITDA margin expanded versus the prior year"

✓ **CORRECT**: "Market share increased 3 percentage points to 18% vs. 15% in 2023"
✗ **INCORRECT**: "Market share increased compared to last year"

✓ **CORRECT**: "Management expects 40-50% revenue growth in FY2025E"
✗ **INCORRECT**: "Management expects strong revenue growth"

### Professional Writing Standards

- **Front-load**: Most important information first
- **Data-driven**: Lead with numbers and metrics
- **Specific**: Concrete examples, not generic statements
- **Objective**: Present facts, acknowledge risks
- **Confident**: State views clearly with supporting evidence
- **Active voice**: "We estimate revenue will reach $500M"
- **Precise**: Avoid "might", "could", "possibly"

### Number Formatting

**Consistency:**
- Billions: $X.XB (e.g., "$2.5B")
- Millions: $XXXM (e.g., "$250M")
- Always specify: YoY, QoQ, CAGR
- Basis points for small margin changes: "500bps"
- Year format: "2024A" (actual), "2025E" (estimate)

### Use "vs." not "versus"
✓ **CORRECT**: "Gross margin of 65% vs. 60% in prior year"
✗ **INCORRECT**: "Gross margin of 65% versus 60%"

---

## Common Pitfalls to Avoid

**⚠️ MOST COMMON MISTAKE: TAKING SHORTCUTS DUE TO LENGTH**

Many reports fail because they use placeholders like "details would be included here" or "see model for data" instead of actually writing/extracting the content. **DO NOT DO THIS.** Write every section in full. Extract every table. Embed every chart. Use whatever tokens are needed.

1. **Rewriting Task 1 content**: DO NOT rewrite the 6-8K words from Task 1. Use almost verbatim - just reformat and add charts. Focus writing effort on quantitative sections (projections, scenarios, valuation).
2. **Sparse pages**: Every page must have BOTH text AND visuals. Target 60-80% page density. Insert charts every 200-300 words.
3. **Grouping charts at end**: Charts must be interspersed throughout text, not grouped. Place chart immediately after paragraph discussing that topic.
4. **Writing in markdown**: Use DOCX format, NOT markdown
5. **Skipping Page 1 format**: Must follow exact institutional format
6. **Generic bullets**: Page 1 bullets need bold headers + specific data
7. **Short sections**: Must meet minimum word counts
8. **Thin assumptions**: Projection Assumptions MUST be 2,000-3,000 words with product-by-product and region-by-region detail
9. **Vague scenarios**: Must have specific parameters for Bull/Base/Bear
10. **Plain text URLs**: All citations must be clickable hyperlinks
11. **Missing statistical summary**: Comps table must have max/75th/median/25th/min
12. **Charts not embedded**: All 25-35 charts must be IN document, not just referenced
13. **Numbers don't match model**: Verify all figures against source
14. **Skipping verification**: Quality check is NOT optional

---

## Success Criteria

A successful equity research report should:

1. **Meet all length requirements**
   - 30-50 pages (MINIMUM 30)
   - 10,000-15,000 words (MINIMUM 10,000)
   - 25-35 charts embedded
   - 12-20 tables included

2. **Have properly formatted Page 1**
   - "INITIATING COVERAGE" header
   - Rating box, analyst info, chart, bullets, table

3. **Meet all section word count minimums**
   - Especially Projection Assumptions (2,000-3,000) ⭐
   - And Scenario Analysis (1,500-2,000) ⭐

4. **Include all 4 mandatory charts**
   - Revenue by product (stacked area) ⭐
   - Revenue by geography (stacked bar) ⭐
   - DCF sensitivity (heatmap) ⭐
   - Valuation football field ⭐

5. **Have management bios**
   - 300-400 words each for 3-4 key executives

6. **Include comprehensive comps table**
   - With statistical summary (max/75th/median/25th/min)

7. **Have all citations as clickable hyperlinks**
   - Test multiple links to verify they work

8. **Be professionally formatted**
   - 60-80% page density
   - No markdown syntax visible
   - Charts and tables embedded properly

9. **Have numbers matching model exactly**
   - Verify all figures against Excel model

10. **Enable informed investment decision**
    - Client should understand company, valuation, risks
    - Should be indistinguishable from JPM/GS/MS research

---

## Output Files

**Primary Deliverable:**
`[Company]_Initiation_Report_[Date].docx`

**Example**: `Tesla_Initiation_Report_2024-10-27.docx`

**Supporting Deliverable:**
`[Company]_Financial_Model_[Date].xlsx` (from Task 2)

**Both files should be packaged together for final delivery.**

---

## Final Note

This is the culmination of all equity research work from Tasks 1-4. The output should be:
- **Comprehensive**: 30-50 pages covering all aspects
- **Professional**: Indistinguishable from major investment bank research
- **Actionable**: Enables reader to make informed investment decision
- **Publication-ready**: Can be delivered directly to clients

**Standard**: JPMorgan, Goldman Sachs, Morgan Stanley institutional equity research.

**Quality bar**: Client-ready initiation report suitable for publication.

---

## 🔥 FINAL REMINDER: NO SHORTCUTS, NO COMPROMISES

**Use whatever tokens are needed to deliver a complete, professional report.**

This is not a draft. This is not a summary. This is not an outline. This is the **FINAL PUBLICATION-READY REPORT**.

- Write every section in full (10,000-15,000 words minimum)
- Embed every chart (all 25-35 charts throughout)
- Extract and include every table (12-20 tables minimum)
- Copy all Company 101 content from Task 1 verbatim (6-8K words)
- Write detailed projection assumptions (2,000-3,000 words)
- Write comprehensive scenario analysis (1,500-2,000 words)
- Achieve 30-50 pages minimum with 60-80% page density

**If running low on tokens, that's expected and acceptable for this task. Keep going.**

This represents the complete professional work product. Deliver institutional-quality research worthy of a $1M+ investment decision.
