---
name: thesis-tracker
description: Maintain and update investment theses for portfolio positions and watchlist names. Track key data points, catalysts, and thesis milestones over time. Use when updating a thesis with new information, reviewing position rationale, or checking if a thesis is still intact. Triggers on "update thesis for [company]", "is my thesis still intact", "thesis check", "add data point to [company]", or "review my positions".
---

# Thesis Tracker

## Workflow

### Step 1: Define or Load Thesis

If creating a new thesis:
- **Company**: Name and ticker
- **Position**: Long or Short
- **Thesis statement**: 1-2 sentence core thesis (e.g., "Long ACME — margin expansion from pricing power + operating leverage as mix shifts to software")
- **Key pillars**: 3-5 supporting arguments
- **Key risks**: 3-5 risks that would invalidate the thesis
- **Catalysts**: Upcoming events that could prove/disprove the thesis (earnings, product launches, regulatory decisions)
- **Target price / valuation**: What's it worth if the thesis plays out
- **Stop-loss trigger**: What would make you exit

If updating an existing thesis, ask the user for the new data point or development.

### Step 2: Update Log

For each new data point or development:

- **Date**: When this happened
- **Data point**: What changed (earnings beat, management departure, competitor move, etc.)
- **Thesis impact**: Does this strengthen, weaken, or neutralize a specific pillar?
- **Action**: No change / Increase position / Trim / Exit
- **Updated conviction**: High / Medium / Low

### Step 3: Thesis Scorecard

Maintain a running scorecard:

| Pillar | Original Expectation | Current Status | Trend |
|--------|---------------------|----------------|-------|
| Revenue growth >20% | On track | Q3 was 22% | Stable |
| Margin expansion | Behind | Margins flat YoY | Concerning |
| New product launch | Pending | Delayed to Q2 | Watch |

### Step 4: Catalyst Calendar

Track upcoming catalysts:

| Date | Event | Expected Impact | Notes |
|------|-------|-----------------|-------|
| | | | |

### Step 5: Output

Thesis summary suitable for:
- Morning meeting discussion
- Portfolio review
- Risk committee presentation

Format: Concise markdown or Word doc with the scorecard, recent updates, and current conviction level.

## Important Notes

- A thesis should be falsifiable — if nothing could disprove it, it's not a thesis
- Track disconfirming evidence as rigorously as confirming evidence
- Review theses at least quarterly, even when nothing dramatic has happened
- If the user manages multiple positions, offer to do a full portfolio thesis review
- Store thesis data in a structured format so it can be referenced across sessions
