---
description: Fill out a 3-statement financial model template
argument-hint: "[path to template file]"
---

Load the `3-statement-model` skill and populate a 3-statement financial model (Income Statement, Balance Sheet, Cash Flow Statement).

If a file path is provided, use it as the template. Otherwise ask the user for their model template.
