---
description: Create a competitive landscape analysis
argument-hint: "[company or industry]"
---

Load the `competitive-analysis` skill and build a competitive landscape analysis for the specified company or industry.

If a company/industry is provided as an argument, use it. Otherwise ask the user what they want to analyze.
