---
description: Build an LBO model for a PE acquisition
argument-hint: "[company name or deal details]"
---

Load the `lbo-model` skill and build a leveraged buyout model for the specified company or deal.

If a company name is provided as an argument, use it. Otherwise ask the user for the target company and deal parameters.
