---
name: clean-data-xls
description: Clean up messy spreadsheet data — trim whitespace, fix inconsistent casing, convert numbers-stored-as-text, standardize dates, remove duplicates, and flag mixed-type columns. Use when data is messy, inconsistent, or needs prep before analysis. Triggers on "clean this data", "clean up this sheet", "normalize this data", "fix formatting", "dedupe", "standardize this column", "this data is messy".
---

# Clean Data

Clean messy data in the active sheet or a specified range.

## Environment

- **If running inside Excel (Office Add-in / Office JS):** Use Office JS directly (`Excel.run(async (context) => {...})`). Read via `range.values`, write helper-column formulas via `range.formulas = [["=TRIM(A2)"]]`. The in-place vs helper-column decision still applies.
- **If operating on a standalone .xlsx file:** Use Python/openpyxl.

## Workflow

### Step 1: Scope

- If a range is given (e.g. `A1:F200`), use it
- Otherwise use the full used range of the active sheet
- Profile each column: detect its dominant type (text / number / date) and identify outliers

### Step 2: Detect issues

| Issue | What to look for |
|---|---|
| Whitespace | leading/trailing spaces, double spaces |
| Casing | inconsistent casing in categorical columns (`usa` / `USA` / `Usa`) |
| Number-as-text | numeric values stored as text; stray `$`, `,`, `%` in number cells |
| Dates | mixed formats in the same column (`3/8/26`, `2026-03-08`, `March 8 2026`) |
| Duplicates | exact-duplicate rows and near-duplicates (case/whitespace differences) |
| Blanks | empty cells in otherwise-populated columns |
| Mixed types | a column that's 98% numbers but has 3 text entries |
| Encoding | mojibake (`Ã©`, `â€™`), non-printing characters |
| Errors | `#REF!`, `#N/A`, `#VALUE!`, `#DIV/0!` |

### Step 3: Propose fixes

Show a summary table before changing anything:

| Column | Issue | Count | Proposed Fix |
|---|---|---|---|

### Step 4: Apply

- **Prefer formulas over hardcoded cleaned values** — where the cleaned output can be expressed as a formula (e.g. `=TRIM(A2)`, `=VALUE(SUBSTITUTE(B2,"$",""))`, `=UPPER(C2)`, `=DATEVALUE(D2)`), write the formula in an adjacent helper column rather than computing the result in Python and overwriting the original. This keeps the transformation transparent and auditable.
- Only overwrite in place with computed values when the user explicitly asks for it, or when no sensible formula equivalent exists (e.g. encoding/mojibake repair)
- For destructive operations (removing duplicates, filling blanks, overwriting originals), confirm with the user first
- After each category of fix (whitespace → casing → number conversion → dates → dedup), show the user a sample of what changed and get confirmation before moving to the next category
- Report a before/after summary of what changed
