---
name: skill-creator
description: Guide for creating effective skills. This skill should be used when users want to create a new skill (or update an existing skill) that extends Claude's capabilities with specialized knowledge, workflows, or tool integrations.
license: Complete terms in LICENSE.txt
---

# Skill Creator

This skill provides guidance for creating effective skills.

## About Skills

Skills are modular, self-contained packages that extend Claude's capabilities by providing
specialized knowledge, workflows, and tools. Think of them as "onboarding guides" for specific
domains or tasks—they transform Claude from a general-purpose agent into a specialized agent
equipped with procedural knowledge that no model can fully possess.

### What Skills Provide

1. Specialized workflows - Multi-step procedures for specific domains
2. Tool integrations - Instructions for working with specific file formats or APIs
3. Domain expertise - Company-specific knowledge, schemas, business logic
4. Bundled resources - Scripts, references, and assets for complex and repetitive tasks

## Core Principles

### Concise is Key

The context window is a public good. Skills share the context window with everything else Claude needs: system prompt, conversation history, other Skills' metadata, and the actual user request.

**Default assumption: Claude is already very smart.** Only add context Claude doesn't already have. Challenge each piece of information: "Does Claude really need this explanation?" and "Does this paragraph justify its token cost?"

Prefer concise examples over verbose explanations.

### Set Appropriate Degrees of Freedom

Match the level of specificity to the task's fragility and variability:

**High freedom (text-based instructions)**: Use when multiple approaches are valid, decisions depend on context, or heuristics guide the approach.

**Medium freedom (pseudocode or scripts with parameters)**: Use when a preferred pattern exists, some variation is acceptable, or configuration affects behavior.

**Low freedom (specific scripts, few parameters)**: Use when operations are fragile and error-prone, consistency is critical, or a specific sequence must be followed.

Think of Claude as exploring a path: a narrow bridge with cliffs needs specific guardrails (low freedom), while an open field allows many routes (high freedom).

### Anatomy of a Skill

Every skill consists of a required SKILL.md file and optional bundled resources:

```
skill-name/
├── SKILL.md (required)
│   ├── YAML frontmatter metadata (required)
│   │   ├── name: (required)
│   │   └── description: (required)
│   └── Markdown instructions (required)
└── Bundled Resources (optional)
    ├── scripts/          - Executable code (Python/Bash/etc.)
    ├── references/       - Documentation intended to be loaded into context as needed
    └── assets/           - Files used in output (templates, icons, fonts, etc.)
```

#### SKILL.md (required)

Every SKILL.md consists of:

- **Frontmatter** (YAML): Contains `name` and `description` fields. These are the only fields that Claude reads to determine when the skill gets used, thus it is very important to be clear and comprehensive in describing what the skill is, and when it should be used.
- **Body** (Markdown): Instructions and guidance for using the skill. Only loaded AFTER the skill triggers (if at all).

#### Bundled Resources (optional)

##### Scripts (`scripts/`)

Executable code (Python/Bash/etc.) for tasks that require deterministic reliability or are repeatedly rewritten.

- **When to include**: When the same code is being rewritten repeatedly or deterministic reliability is needed
- **Example**: `scripts/rotate_pdf.py` for PDF rotation tasks
- **Benefits**: Token efficient, deterministic, may be executed without loading into context
- **Note**: Scripts may still need to be read by Claude for patching or environment-specific adjustments

##### References (`references/`)

Documentation and reference material intended to be loaded as needed into context to inform Claude's process and thinking.

- **When to include**: For documentation that Claude should reference while working
- **Examples**: `references/finance.md` for financial schemas, `references/mnda.md` for company NDA template, `references/policies.md` for company policies, `references/api_docs.md` for API specifications
- **Use cases**: Database schemas, API documentation, domain knowledge, company policies, detailed workflow guides
- **Benefits**: Keeps SKILL.md lean, loaded only when Claude determines it's needed
- **Best practice**: If files are large (>10k words), include grep search patterns in SKILL.md
- **Avoid duplication**: Information should live in either SKILL.md or references files, not both. Prefer references files for detailed information unless it's truly core to the skill—this keeps SKILL.md lean while making information discoverable without hogging the context window. Keep only essential procedural instructions and workflow guidance in SKILL.md; move detailed reference material, schemas, and examples to references files.

##### Assets (`assets/`)

Files not intended to be loaded into context, but rather used within the output Claude produces.

- **When to include**: When the skill needs files that will be used in the final output
- **Examples**: `assets/logo.png` for brand assets, `assets/slides.pptx` for PowerPoint templates, `assets/frontend-template/` for HTML/React boilerplate, `assets/font.ttf` for typography
- **Use cases**: Templates, images, icons, boilerplate code, fonts, sample documents that get copied or modified
- **Benefits**: Separates output resources from documentation, enables Claude to use files without loading them into context

#### What to Not Include in a Skill

A skill should only contain essential files that directly support its functionality. Do NOT create extraneous documentation or auxiliary files, including:

- README.md
- INSTALLATION_GUIDE.md
- QUICK_REFERENCE.md
- CHANGELOG.md
- etc.

The skill should only contain the information needed for an AI agent to do the job at hand. It should not contain auxilary context about the process that went into creating it, setup and testing procedures, user-facing documentation, etc. Creating additional documentation files just adds clutter and confusion.

### Progressive Disclosure Design Principle

Skills use a three-level loading system to manage context efficiently:

1. **Metadata (name + description)** - Always in context (~100 words)
2. **SKILL.md body** - When skill triggers (<5k words)
3. **Bundled resources** - As needed by Claude (Unlimited because scripts can be executed without reading into context window)

#### Progressive Disclosure Patterns

Keep SKILL.md body to the essentials and under 500 lines to minimize context bloat. Split content into separate files when approaching this limit. When splitting out content into other files, it is very important to reference them from SKILL.md and describe clearly when to read them, to ensure the reader of the skill knows they exist and when to use them.

**Key principle:** When a skill supports multiple variations, frameworks, or options, keep only the core workflow and selection guidance in SKILL.md. Move variant-specific details (patterns, examples, configuration) into separate reference files.

**Pattern 1: High-level guide with references**

```markdown
# PDF Processing

## Quick start

Extract text with pdfplumber:
[code example]

## Advanced features

- **Form filling**: See [FORMS.md](FORMS.md) for complete guide
- **API reference**: See [REFERENCE.md](REFERENCE.md) for all methods
- **Examples**: See [EXAMPLES.md](EXAMPLES.md) for common patterns
```

Claude loads FORMS.md, REFERENCE.md, or EXAMPLES.md only when needed.

**Pattern 2: Domain-specific organization**

For Skills with multiple domains, organize content by domain to avoid loading irrelevant context:

```
bigquery-skill/
├── SKILL.md (overview and navigation)
└── reference/
    ├── finance.md (revenue, billing metrics)
    ├── sales.md (opportunities, pipeline)
    ├── product.md (API usage, features)
    └── marketing.md (campaigns, attribution)
```

When a user asks about sales metrics, Claude only reads sales.md.

Similarly, for skills supporting multiple frameworks or variants, organize by variant:

```
cloud-deploy/
├── SKILL.md (workflow + provider selection)
└── references/
    ├── aws.md (AWS deployment patterns)
    ├── gcp.md (GCP deployment patterns)
    └── azure.md (Azure deployment patterns)
```

When the user chooses AWS, Claude only reads aws.md.

**Pattern 3: Conditional details**

Show basic content, link to advanced content:

```markdown
# DOCX Processing

## Creating documents

Use docx-js for new documents. See [DOCX-JS.md](DOCX-JS.md).

## Editing documents

For simple edits, modify the XML directly.

**For tracked changes**: See [REDLINING.md](REDLINING.md)
**For OOXML details**: See [OOXML.md](OOXML.md)
```

Claude reads REDLINING.md or OOXML.md only when the user needs those features.

**Important guidelines:**

- **Avoid deeply nested references** - Keep references one level deep from SKILL.md. All reference files should link directly from SKILL.md.
- **Structure longer reference files** - For files longer than 100 lines, include a table of contents at the top so Claude can see the full scope when previewing.

## Skill Creation Process

Skill creation involves these steps:

1. Understand the skill with concrete examples
2. Plan reusable skill contents (scripts, references, assets)
3. Initialize the skill (run init_skill.py)
4. Edit the skill (implement resources and write SKILL.md)
5. Package the skill (run package_skill.py)
6. Iterate based on real usage

Follow these steps in order, skipping only if there is a clear reason why they are not applicable.

### Step 1: Understanding the Skill with Concrete Examples

Skip this step only when the skill's usage patterns are already clearly understood. It remains valuable even when working with an existing skill.

To create an effective skill, clearly understand concrete examples of how the skill will be used. This understanding can come from either direct user examples or generated examples that are validated with user feedback.

For example, when building an image-editor skill, relevant questions include:

- "What functionality should the image-editor skill support? Editing, rotating, anything else?"
- "Can you give some examples of how this skill would be used?"
- "I can imagine users asking for things like 'Remove the red-eye from this image' or 'Rotate this image'. Are there other ways you imagine this skill being used?"
- "What would a user say that should trigger this skill?"

To avoid overwhelming users, avoid asking too many questions in a single message. Start with the most important questions and follow up as needed for better effectiveness.

Conclude this step when there is a clear sense of the functionality the skill should support.

### Step 2: Planning the Reusable Skill Contents

To turn concrete examples into an effective skill, analyze each example by:

1. Considering how to execute on the example from scratch
2. Identifying what scripts, references, and assets would be helpful when executing these workflows repeatedly

Example: When building a `pdf-editor` skill to handle queries like "Help me rotate this PDF," the analysis shows:

1. Rotating a PDF requires re-writing the same code each time
2. A `scripts/rotate_pdf.py` script would be helpful to store in the skill

Example: When designing a `frontend-webapp-builder` skill for queries like "Build me a todo app" or "Build me a dashboard to track my steps," the analysis shows:

1. Writing a frontend webapp requires the same boilerplate HTML/React each time
2. An `assets/hello-world/` template containing the boilerplate HTML/React project files would be helpful to store in the skill

Example: When building a `big-query` skill to handle queries like "How many users have logged in today?" the analysis shows:

1. Querying BigQuery requires re-discovering the table schemas and relationships each time
2. A `references/schema.md` file documenting the table schemas would be helpful to store in the skill

To establish the skill's contents, analyze each concrete example to create a list of the reusable resources to include: scripts, references, and assets.

### Step 3: Initializing the Skill

At this point, it is time to actually create the skill.

Skip this step only if the skill being developed already exists, and iteration or packaging is needed. In this case, continue to the next step.

When creating a new skill from scratch, always run the `init_skill.py` script. The script conveniently generates a new template skill directory that automatically includes everything a skill requires, making the skill creation process much more efficient and reliable.

Usage:

```bash
scripts/init_skill.py <skill-name> --path <output-directory>
```

The script:

- Creates the skill directory at the specified path
- Generates a SKILL.md template with proper frontmatter and TODO placeholders
- Creates example resource directories: `scripts/`, `references/`, and `assets/`
- Adds example files in each directory that can be customized or deleted

After initialization, customize or remove the generated SKILL.md and example files as needed.

### Step 4: Edit the Skill

When editing the (newly-generated or existing) skill, remember that the skill is being created for another instance of Claude to use. Include information that would be beneficial and non-obvious to Claude. Consider what procedural knowledge, domain-specific details, or reusable assets would help another Claude instance execute these tasks more effectively.

#### Learn Proven Design Patterns

Consult these helpful guides based on your skill's needs:

- **Multi-step processes**: See references/workflows.md for sequential workflows and conditional logic
- **Specific output formats or quality standards**: See references/output-patterns.md for template and example patterns

These files contain established best practices for effective skill design.

#### Start with Reusable Skill Contents

To begin implementation, start with the reusable resources identified above: `scripts/`, `references/`, and `assets/` files. Note that this step may require user input. For example, when implementing a `brand-guidelines` skill, the user may need to provide brand assets or templates to store in `assets/`, or documentation to store in `references/`.

Added scripts must be tested by actually running them to ensure there are no bugs and that the output matches what is expected. If there are many similar scripts, only a representative sample needs to be tested to ensure confidence that they all work while balancing time to completion.

Any example files and directories not needed for the skill should be deleted. The initialization script creates example files in `scripts/`, `references/`, and `assets/` to demonstrate structure, but most skills won't need all of them.

#### Update SKILL.md

**Writing Guidelines:** Always use imperative/infinitive form.

##### Frontmatter

Write the YAML frontmatter with `name` and `description`:

- `name`: The skill name
- `description`: This is the primary triggering mechanism for your skill, and helps Claude understand when to use the skill.
  - Include both what the Skill does and specific triggers/contexts for when to use it.
  - Include all "when to use" information here - Not in the body. The body is only loaded after triggering, so "When to Use This Skill" sections in the body are not helpful to Claude.
  - Example description for a `docx` skill: "Comprehensive document creation, editing, and analysis with support for tracked changes, comments, formatting preservation, and text extraction. Use when Claude needs to work with professional documents (.docx files) for: (1) Creating new documents, (2) Modifying or editing content, (3) Working with tracked changes, (4) Adding comments, or any other document tasks"

Do not include any other fields in YAML frontmatter.

##### Body

Write instructions for using the skill and its bundled resources.

### Step 5: Packaging a Skill

Once development of the skill is complete, it must be packaged into a distributable .skill file that gets shared with the user. The packaging process automatically validates the skill first to ensure it meets all requirements:

```bash
scripts/package_skill.py <path/to/skill-folder>
```

Optional output directory specification:

```bash
scripts/package_skill.py <path/to/skill-folder> ./dist
```

The packaging script will:

1. **Validate** the skill automatically, checking:

   - YAML frontmatter format and required fields
   - Skill naming conventions and directory structure
   - Description completeness and quality
   - File organization and resource references

2. **Package** the skill if validation passes, creating a .skill file named after the skill (e.g., `my-skill.skill`) that includes all files and maintains the proper directory structure for distribution. The .skill file is a zip file with a .skill extension.

If validation fails, the script will report the errors and exit without creating a package. Fix any validation errors and run the packaging command again.

### Step 6: Iterate

After testing the skill, users may request improvements. Often this happens right after using the skill, with fresh context of how the skill performed.

**Iteration workflow:**

1. Use the skill on real tasks
2. Notice struggles or inefficiencies
3. Identify how SKILL.md or bundled resources should be updated
4. Implement changes and test again
