---
description: Build a buyer universe for a sell-side process
argument-hint: "[company or sector]"
---

Load the `buyer-list` skill and build a universe of potential strategic and financial acquirers.

If a company or sector is provided, use it. Otherwise ask the user for the target company details.
