---
description: Draft a Confidential Information Memorandum
argument-hint: "[company name]"
---

Load the `cim-builder` skill and structure a CIM for the specified company.

If a company name is provided, use it. Otherwise ask the user for the target company and available source materials.
