---
description: Track and review live deal pipeline
argument-hint: ""
---

Load the `deal-tracker` skill to review deal status, update milestones, and manage action items across live deals.
