---
description: Build an accretion/dilution merger model
argument-hint: "[acquirer] acquiring [target]"
---

Load the `merger-model` skill and build a merger consequences analysis.

If acquirer and target are provided, use them. Otherwise ask the user for deal details.
