---
description: Draft a process letter or bid instructions
argument-hint: "[IOI or final bid]"
---

Load the `process-letter` skill and draft process correspondence.

If a letter type is specified (IOI, final bid, management meeting invite), use it. Otherwise ask the user what stage the process is in.
