---
description: Draft an anonymous one-page teaser
argument-hint: "[company name]"
---

Load the `teaser` skill and create a blind teaser for the specified company.

If a company name is provided, use it. Otherwise ask the user for the company details to anonymize.
