---
name: buyer-list
description: Build and organize a universe of potential acquirers for sell-side M&A processes. Identifies strategic and financial buyers, assesses fit, and prioritizes outreach. Use when preparing for a sell-side mandate, building a buyer universe, or evaluating potential partners. Triggers on "buyer list", "buyer universe", "potential acquirers", "who would buy this", "strategic buyers", or "financial sponsors".
---

# Buyer List

## Workflow

### Step 1: Understand the Target

- Company description, sector, and business model
- Revenue, EBITDA, and growth profile
- Key assets and capabilities (IP, customer relationships, geographic footprint, team)
- Expected valuation range
- Seller preferences (strategic vs. financial, management continuity, timeline)

### Step 2: Strategic Buyers

Identify strategic acquirers across categories:

**Direct Competitors**
- Companies in the same space that would gain market share
- Rationale: Revenue synergies, eliminate competitor, scale

**Adjacent Players**
- Companies in adjacent markets that could expand into the target's space
- Rationale: Product extension, cross-sell, new market entry

**Vertical Integrators**
- Customers or suppliers that could integrate vertically
- Rationale: Supply chain control, margin capture, strategic lock-in

**Platform Builders**
- Large companies building a platform in the space through M&A
- Rationale: Tuck-in acquisition, fill capability gap

For each strategic buyer, assess:

| Buyer | Sector | Revenue | Strategic Fit | Financial Capacity | M&A Track Record | Likelihood | Priority |
|-------|--------|---------|--------------|-------------------|------------------|------------|----------|
| | | | High/Med/Low | | Active/Moderate/None | | A/B/C |

### Step 3: Financial Sponsors

Identify PE/financial buyers:

**Platform Investors**
- Sponsors looking for a new platform in this sector
- Criteria: Fund size, sector focus, deal size range

**Add-on Buyers**
- Sponsors with existing portfolio companies that could acquire the target as a bolt-on
- Identify the specific portfolio company and synergy rationale

**Growth Equity**
- For earlier-stage or high-growth targets
- Minority vs. majority preference

For each sponsor:

| Sponsor | Fund Size | Sector Focus | Portfolio Overlap | Recent Activity | Priority |
|---------|-----------|-------------|-------------------|-----------------|----------|
| | | | | | A/B/C |

### Step 4: Prioritization

Tier the buyer list:

- **Tier 1 (5-10)**: Highest strategic fit, proven acquirers, clear rationale — contact first
- **Tier 2 (10-15)**: Good fit but less obvious — contact in second wave
- **Tier 3 (10-20)**: Possible but lower probability — contact if process needs broadening

### Step 5: Contact Mapping

For each Tier 1 buyer:
- Key decision maker (CEO, Corp Dev head, Partner)
- Relationship status (existing relationship, cold outreach, need introduction)
- Known preferences or constraints (size, geography, structure)
- Best approach channel

### Step 6: Output

- Excel workbook with:
  - Strategic buyers tab (sorted by tier)
  - Financial sponsors tab (sorted by tier)
  - Contact mapping for Tier 1
  - Summary statistics (total buyers by tier, by type)
- One-page buyer universe summary for the engagement letter or pitch

## Important Notes

- Quality over quantity — a focused list of 30-40 well-researched buyers beats a list of 200 names
- Research recent M&A activity — buyers who just did a deal in the space are either hungry for more or tapped out
- Check for antitrust concerns with direct competitors — flag any that might face regulatory issues
- Financial sponsors: check fund vintage and deployment pace — a fund nearing end of investment period may be more motivated
- Always ask the seller if there are buyers they want included or excluded
- Update the list as the process progresses — move buyers between tiers based on feedback
