---
name: cim-builder
description: Structure and draft a Confidential Information Memorandum for sell-side M&A processes. Organizes company information into a professional, investor-ready document with consistent formatting and narrative flow. Use when preparing sell-side materials, drafting a CIM, or organizing company data for a sale process. Triggers on "CIM", "confidential information memorandum", "offering memorandum", "info memo", "draft CIM", or "sell-side materials".
---

# CIM Builder

## Workflow

### Step 1: Gather Source Materials

Ask for available inputs:
- Management presentations
- Historical financials (3-5 years)
- Budget/forecast
- Company website and marketing materials
- Customer data (anonymized if needed)
- Org chart
- Prior presentations or board decks
- Quality of earnings report (if available)

### Step 2: CIM Structure

Standard CIM table of contents:

**I. Executive Summary** (2-3 pages)
- Company overview — what they do, why they win
- Investment highlights (5-7 key selling points)
- Financial summary — headline revenue, EBITDA, growth, margins
- Transaction overview — what's being sold, indicative timeline

**II. Company Overview** (3-5 pages)
- History and founding story
- Mission and value proposition
- Products and services description
- Business model and revenue streams
- Key differentiators and competitive advantages

**III. Industry Overview** (3-5 pages)
- Market size and growth dynamics (TAM/SAM/SOM)
- Key industry trends and tailwinds
- Competitive landscape
- Regulatory environment
- Barriers to entry

**IV. Growth Opportunities** (2-3 pages)
- Organic growth levers (new products, markets, pricing)
- M&A / add-on opportunities
- Operational improvements
- Technology investments
- White space analysis

**V. Customers & Sales** (3-5 pages)
- Customer overview (number, segments, geography)
- Top customer analysis (anonymized if pre-LOI)
- Customer concentration and retention metrics
- Sales process and go-to-market strategy
- Pipeline and backlog

**VI. Operations** (2-3 pages)
- Organizational structure
- Key personnel
- Facilities and geographic footprint
- Technology and systems
- Supply chain / vendor relationships

**VII. Financial Overview** (5-8 pages)
- Historical income statement (3-5 years)
- Revenue analysis — by segment, geography, customer type
- EBITDA bridge and margin analysis
- Balance sheet overview
- Cash flow summary
- Capital expenditure history
- Working capital analysis
- Management forecast / budget (if included)

**VIII. Appendix**
- Detailed financial statements
- Customer list (anonymized)
- Product catalog
- Management bios

### Step 3: Drafting Guidelines

- **Tone**: Professional, factual, compelling but not hyperbolic
- **Narrative**: Tell a story — why this business is attractive, defensible, and positioned for growth
- **Data-driven**: Support every claim with data. "Strong growth" → "Revenue grew at a 15% CAGR from 2021-2024"
- **Visuals**: Charts and graphs for financial trends, market size, competitive positioning
- **Length**: 40-60 pages total — enough detail to inform first-round bids, not so long buyers won't read it
- **Confidentiality**: Include a disclaimer page. Anonymize sensitive customer data unless seller approves

### Step 4: Output

- Word document (.docx) with professional formatting
- Separate Excel appendix with detailed financials
- Charts and exhibits embedded in the document

## Important Notes

- The CIM is a sales document — lead with strengths, but don't hide material issues (buyers will find them in diligence)
- Investment highlights should address the 3 things every buyer cares about: growth potential, margin profile, and defensibility
- Financial normalization / pro forma adjustments should be clearly labeled and explained
- Work with legal on the confidentiality disclaimer and any regulatory disclosures
- Get management to review for factual accuracy before distribution
- The CIM sets expectations on valuation — make sure the narrative supports the asking price
