---
name: process-letter
description: Draft process letters and bid instructions for sell-side M&A processes. Covers initial indication of interest (IOI) instructions, final bid procedures, and management meeting logistics. Triggers on "process letter", "bid instructions", "IOI letter", "bid procedures", "final round letter", or "management meeting invite".
---

# Process Letter

## Workflow

### Step 1: Determine Letter Type

- **Initial process letter**: Sent with teaser/CIM to outline the process and IOI requirements
- **IOI instructions**: Specific requirements for first-round indications of interest
- **Second round / final bid letter**: Instructions for submitting binding offers after diligence
- **Management meeting invitation**: Logistics for in-person management presentations

### Step 2: Initial Process Letter / IOI Instructions

**Header:**
- Date, deal code name
- "Confidential"
- Addressed to prospective buyer

**Sections:**

1. **Introduction**: Brief overview of the opportunity and the seller's objectives
2. **Process Overview**: Timeline, key dates, expected number of rounds
3. **IOI Requirements**: What to include in the initial indication:
   - Proposed valuation range (enterprise value)
   - Consideration form (cash, stock, earnout, rollover)
   - Financing sources and certainty
   - Key due diligence requirements
   - Indicative timeline to close
   - Any conditions or contingencies
   - Brief description of the buyer and strategic rationale
4. **Submission Details**: Where to send, deadline (date and time), format
5. **Confidentiality Reminder**: Reference to NDA, data room access
6. **Contact Information**: Banker contacts for questions

### Step 3: Final Bid / Second Round Letter

Additional requirements beyond IOI:

1. **Markup of purchase agreement**: Provide the draft SPA/APA and request markup
2. **Detailed financing commitments**: Committed financing letters required
3. **Remaining diligence items**: Specify what confirmatory diligence is expected
4. **Exclusivity terms**: Duration and conditions of any exclusivity period
5. **Regulatory analysis**: Antitrust filing requirements and timeline
6. **Key personnel terms**: Employment agreements, compensation, rollover equity
7. **Binding vs. non-binding**: Clarify what is binding at this stage
8. **Evaluation criteria**: How bids will be evaluated (price, certainty, speed, fit)

### Step 4: Management Meeting Invitation

1. **Logistics**: Date, time, location (or video link), duration
2. **Attendees**: Who from the company will present, who from the buyer should attend
3. **Agenda**: Typical management presentation agenda (overview, financials, operations, growth, Q&A)
4. **Ground rules**: No recording, confidentiality, questions format
5. **Materials**: What will be distributed (presentation deck, data room access)
6. **Follow-up**: Process for submitting additional questions after the meeting

### Step 5: Output

- Word document (.docx) with professional letter formatting
- Firm letterhead placeholder
- Track changes version for client review

## Important Notes

- Process letters set the tone for the entire deal — be clear, professional, and organized
- Deadlines should be firm but reasonable — typically 2-3 weeks for IOIs, 3-4 weeks for final bids
- Always include the evaluation criteria — buyers want to know how they'll be judged
- Coordinate with legal on any representations or commitments in the letter
- Client should review and approve before sending — they may want to adjust tone or terms
- Keep a log of who received each letter and when — this becomes the process tracker
