---
name: fsi-strip-profile
description: |
  Creates professional investment banking strip profiles (company profiles) for pitch books, deal materials, and client presentations. Generates 1-4 information-dense slides with quadrant layouts, charts, and tables.
---

## Workflow

### 1. Clarify Requirements
- **Ask the user**: Single-slide or multi-slide (3-4 slides)?
- **Ask the user**: Any specific focus areas or topics to emphasize?
- **Only after user confirms**, proceed to research

### 2. Research & Planning
**Data Sources:**
- **Primary**: Company filings (BamSEC, SEC EDGAR - "Item 1. Business", MD&A), investor presentations, corporate website
- **Market data**: Bloomberg, FactSet, CapIQ (price, shares, market cap, net debt, EV, ownership)
- **Estimates**: FactSet/CapIQ consensus for NTM revenue, EBITDA, EPS
- **News**: Press releases from last 90 days, M&A activity, guidance changes

**Required Metrics:**
- **Financials**: Revenue, EBITDA, margins (%), EPS, FCF for ±3 years
- **Valuation**: Market Cap, EV, EV/Revenue, EV/EBITDA, P/E multiples
- **Growth**: YoY growth rates (%)
- **Ownership**: Top 5 shareholders with % ownership
- **Segments**: Product mix and/or geographic mix (% breakdown)

**Normalization:**
- Convert all amounts to consistent currency
- Scale consistently ($mm or $bn throughout, not mixed)

**Before Building:**
- Print outline to chat with 4-5 bullet points per item (actual numbers, no placeholders)
- Print style choices: fonts, colors (hex codes), chart types for each data set
- Get user alignment: "Does this outline and visual strategy align with your vision?"

### 3. Slide-by-Slide Creation
**CRITICAL: You MUST create ONE slide at a time and get user approval before proceeding to the next slide.**

**For EACH slide:**
1. Create ONLY this one slide with PptxGenJS
2. **MANDATORY: Convert to image for review** - You MUST convert slides to images so you can visually verify them:
   ```bash
   soffice --headless --convert-to pdf presentation.pptx
   pdftoppm -jpeg -r 150 -f 1 -l 1 presentation.pdf slide
   ```
3. **MANDATORY VISUAL REVIEW**: You MUST carefully examine the rendered slide image before proceeding:
   - **Text overlap check**: Scan every text element - do any labels, bullets, or titles collide with each other?
   - **Text cutoff check**: Is any text truncated at boundaries? Are all words fully visible?
   - **Chart boundary check**: Do charts stay within their containers? Are ALL axis labels fully visible?
   - **Quadrant integrity**: Does content in one quadrant bleed into adjacent quadrants?
4. **If ANY overlap or cutoff is detected**: Fix immediately using these strategies in order:
   - **First**: Reduce font size (go down 1-2pt)
   - **Second**: Shorten text (abbreviate, remove less critical info)
   - **Third**: Adjust element positions or container sizes
   - **Re-render and verify again** - do not proceed until all text fits cleanly
5. Show slide image to user with download link
6. **STOP and wait for explicit user approval** before creating the next slide. Do NOT proceed until user confirms.

**YOU MUST CHECK FOR THESE SPECIFIC ISSUES ON EVERY PAGE:**
- Table rows colliding with text below them
- Chart x-axis labels cut off at bottom
- Long bullet points wrapping into adjacent content
- Quadrant content bleeding into adjacent quadrants
- Title text overlapping with content below
- Legend text overlapping with chart elements
- Footer/source text colliding with main content

---

## Slide Format Requirements

### Information Density is Critical

**The #1 goal is MAXIMUM information density.** A busy executive should understand the entire company story in 30 seconds. Fill every quadrant to capacity.

**Per quadrant targets:**
- **Company Overview**: 6-8 bullets minimum (HQ, founded, employees, CEO/CFO, market cap, ticker, industry, key stat)
- **Business & Positioning**: 6-8 bullets (revenue drivers, products, market share %, competitive moat, customer count, geographic mix)
- **Key Financials**: Table with 8-10 rows OR chart + 4-5 key metrics (Revenue, EBITDA, margins, EPS, FCF, growth rates, valuation multiples)
- **Fourth quadrant**: 5-7 bullets (ownership %, recent M&A, developments, catalysts)

**Information packing techniques:**
- Combine related facts: "HQ: Austin, TX; Founded: 2003; 140K employees"
- Always include numbers: "$50B revenue" not "large revenue"
- Add context: "EBITDA margin: 25% (vs. 18% industry avg)"
- Include YoY changes: "Revenue: $125M (+28% YoY)"
- Use percentages: "Enterprise: 62% of revenue"

**If a quadrant looks sparse, add more:**
- Segment breakdowns with %
- Geographic revenue splits
- Customer concentration (top 10 = X%)
- Recent contract wins with $ values
- Guidance vs. consensus
- Insider ownership %

**Line spacing - use single textbox per section:**
```python
def add_section(slide, x, y, w, header_text, bullets, header_size=10, bullet_size=8):
    """Header + bullets in single textbox with natural spacing"""
    tb = slide.shapes.add_textbox(x, y, w, Inches(len(bullets) * 0.18 + 0.3))
    tf = tb.text_frame
    tf.word_wrap = True

    # Header paragraph
    p = tf.paragraphs[0]
    p.text = header_text
    p.font.bold = True
    p.font.size = Pt(header_size)
    p.font.color.rgb = RGBColor(0, 51, 102)
    p.space_after = Pt(6)  # Small gap after header

    # Bullet paragraphs
    for bullet in bullets:
        p = tf.add_paragraph()
        p.text = bullet
        p.font.size = Pt(bullet_size)
        p.space_after = Pt(3)
    return tb
```

**Key spacing principles:**
- Put header + bullets in SAME textbox (no separate header textbox)
- Use `space_after = Pt(6)` after header, `Pt(3)` between bullets
- Don't hardcode gaps - let paragraph spacing handle it naturally
- If content overflows, reduce font by 1pt rather than removing content

---

- **3-4 dense slides** - use quadrants, columns, tables, charts
- **Bullets for ALL body text** - NEVER paragraphs. **Use ONE textbox per section with all bullets inside** - do NOT create separate textboxes for each bullet point. Use PptxGenJS bullet formatting:
  ```javascript
  // CORRECT: Single textbox with bullet list - each array item becomes a bullet
  // Position in top-left quadrant (Company Overview) - after header with accent bar
  slide.addText(
    [
      { text: 'Headquarters: Austin, Texas; Founded 2003', options: { bullet: { indent: 10 }, breakLine: true } },
      { text: 'Employees: 140,000+ globally across 6 continents', options: { bullet: { indent: 10 }, breakLine: true } },
      { text: 'CEO: Elon Musk; CFO: Vaibhav Taneja', options: { bullet: { indent: 10 }, breakLine: true } },
      { text: 'Market Cap: $850B (#6 globally by market cap)', options: { bullet: { indent: 10 }, breakLine: true } },
      { text: 'Segments: Automotive (85%), Energy (10%), Services (5%)', options: { bullet: { indent: 10 } } }
    ],
    { x: 0.45, y: 0.95, w: 4.5, h: 2.6, fontSize: 11, fontFace: 'Arial', valign: 'top', paraSpaceAfter: 6 }
  );

  // WRONG: Multiple separate textboxes for each bullet - causes alignment issues
  // slide.addText('Headquarters: Austin', { x: 0.5, y: 1.0, bullet: true });
  ```

  **Bullet formatting tips:**
  - `bullet: { indent: 10 }` - controls bullet indentation (smaller = tighter)
  - `paraSpaceAfter: 6` - space after each paragraph in points
  - Pack multiple related facts into each bullet (e.g., "HQ: Austin; Founded: 2003")
  - Include specific numbers and percentages for information density
- **Title case** for titles (not ALL CAPS), left-aligned
- **Consistent fonts** everywhere including tables
- **Company's brand colors** - YOU MUST research actual brand colors via web search before creating slides. Do not guess or assume colors.
- **Follow brand guidelines if provided**

### Visual Reference
See `examples/Nike_Strip_Profile_Example.pptx` for layout inspiration. Adapt colors to each company's brand.

---

## First Page Layout

Must pass "30-second comprehension test" for a busy executive.

### Slide Setup (CRITICAL)
**Use 4:3 aspect ratio** (standard IB pitch book format):
```javascript
const pptx = new pptxgen();
pptx.layout = 'LAYOUT_4x3';  // 10" wide × 7.5" tall - MUST USE THIS
```

### Slide Coordinate System
PptxGenJS uses inches. 4:3 slide = **10" wide × 7.5" tall**.
- **x**: horizontal position from left edge (0 = left, 10 = right)
- **y**: vertical position from top edge (0 = top, 7.5 = bottom)
- **Content must stay within bounds** - leave 0.3" margin on all sides

### First Page Positioning (in inches)
```
┌─────────────────────────────────────────────────────────────────┐
│ y=0.2  Title: Company Name (Ticker)                             │
├────────────────────────────┬────────────────────────────────────┤
│ y=0.6  Company Overview    │ y=0.6  Business & Positioning      │
│ x=0.3, w=4.7               │ x=5.0, w=4.7                       │
│ h=3.0                      │ h=3.0                              │
├────────────────────────────┼────────────────────────────────────┤
│ y=3.7  Key Financials      │ y=3.7  Stock/Recent Developments   │
│ x=0.3, w=4.7               │ x=5.0, w=4.7                       │
│ h=3.5                      │ h=3.5                              │
└────────────────────────────┴────────────────────────────────────┘
                                                            y=7.5
```

### Title Section (y=0.2)
**Company Name (Ticker)** - Example: `Tesla, Inc. (TSLA)`
```javascript
slide.addText('Tesla, Inc. (TSLA)', { x: 0.3, y: 0.2, w: 9.4, h: 0.35, fontSize: 18, bold: true });
```

### 4-Quadrant Layout (y=0.6 to y=7.2)

| Quadrant | Position | Content |
|----------|----------|---------|
| **1** | x=0.3, y=0.6, w=4.7, h=3.0 | **Company Overview**: HQ, founded, key stats, business summary (4-5 bullets) |
| **2** | x=5.0, y=0.6, w=4.7, h=3.0 | **Business & Positioning**: revenue drivers, products/services, competitive position, growth drivers (4-5 bullets) |
| **3** | x=0.3, y=3.7, w=4.7, h=3.5 | **Key Financials**: Revenue, EBITDA, margins, EPS, FCF + Valuation (Mkt Cap, EV, multiples) — **table OR chart, not both** |
| **4** | x=5.0, y=3.7, w=4.7, h=3.5 | **For public companies**: 1Y stock price chart + top shareholders. **For private**: Recent developments or Ownership/M&A history |

### Font Sizes - USE THESE EXACT VALUES
| Element | Size | Notes |
|---------|------|-------|
| Slide title | 24pt | Bold, company brand color |
| Quadrant headers | 14pt | Bold, with accent bar |
| Body/bullet text | 11pt | Regular weight |
| Table text | 10pt | Use 9pt for dense tables |
| Chart labels | 9pt | Keep labels short |
| Source/footer | 8pt | Bottom of slide |

**CRITICAL: If text overflows, REDUCE font size by 1pt and re-render.**

### Visual Accents (REQUIRED)
Each quadrant header MUST have a colored accent bar to the left:
```javascript
// Add accent bar for quadrant header
slide.addShape(pptx.shapes.RECTANGLE, {
  x: 0.3, y: 0.6, w: 0.08, h: 0.25,
  fill: { color: 'E31937' }  // Use company brand color
});
slide.addText('Company Overview', {
  x: 0.45, y: 0.6, w: 4.5, h: 0.3, fontSize: 14, bold: true, fontFace: 'Arial'
});
```

**Visual elements to include:**
- Accent bars next to all section headers (brand color)
- Thin horizontal divider line between top and bottom quadrants
- Company logo in top-right corner if available
- Subtle gridlines in tables (light gray #CCCCCC)

### First Page Formatting
- **Font: Arial** (or as specified by user/brand guidelines)
- **Quadrant titles**: Title Case (not ALL CAPS), e.g., "Company Overview" not "COMPANY OVERVIEW"
- **Bullets**: Bold key terms at start, e.g., "**Market Position:** Leading global manufacturer..."
- White background only — no boxes, fills, or shading
- Section headers: bold text, follow brand guidelines for styling
- All quadrants equally sized and aligned

---

## Subsequent Pages: Free-Form Layouts

- Two-column (40/60 or 50/50), full-slide charts, or sidebar layouts
- Each page elaborates on first page content
- Maintain consistent typography and color scheme
- Suggested flow: Products/Market → Financial Analysis → Leadership

---

## Charts (Multi-Slide Profiles)

**For multi-slide profiles**: Include 2-3 actual PptxGenJS charts. Never use placeholder divs or static images.

**For single-slide profiles**: Use tables for financials (more space-efficient). Only add a chart if it replaces the table, not in addition to it.

| Data Type | Chart Type |
|-----------|------------|
| Revenue trends | Line or column (multi-year) |
| Geographic breakdown | Horizontal bar |
| Product mix | Pie with percentages |
| Financial comparison | Column |
| Stock price (1Y daily) | Line |

### Chart Code Examples

**Horizontal Bar (fits in bottom-right quadrant for 4:3 slide):**
```javascript
slide.addChart(pptx.charts.BAR, [{
  name: 'FY2024 Revenue by Region',
  labels: ['North America', 'EMEA', 'China', 'APLA'],
  values: [21.4, 13.6, 7.6, 6.7]
}], {
  x: 5.0, y: 4.1, w: 4.5, h: 3.0,  // Fits in bottom-right quadrant (4:3)
  barDir: 'bar', chartColors: ['FF6B35'], showValue: true,
  dataLabelFontSize: 10, catAxisLabelFontSize: 10, valAxisLabelFontSize: 10,
  dataLabelFormatCode: '$#,##0.0B',
  title: 'Revenue by Geography', titleFontSize: 12, titleBold: true
});
```

**Pie Chart (fits in bottom-right quadrant for 4:3 slide):**
```javascript
slide.addChart(pptx.charts.PIE, [{
  name: 'Product Mix',
  labels: ['Footwear', 'Apparel', 'Equipment'],
  values: [68, 29, 3]
}], {
  x: 5.0, y: 4.1, w: 4.5, h: 3.0,  // Fits in bottom-right quadrant (4:3)
  showPercent: true, showLegend: true, legendPos: 'r',
  dataLabelFontSize: 10, legendFontSize: 10,
  chartColors: ['FF6B35', '2C2C2C', '4A4A4A'],
  title: 'Revenue Mix FY24', titleFontSize: 12, titleBold: true
});
```

**Line Chart (full width for subsequent slides):**
```javascript
slide.addChart(pptx.charts.LINE, [{
  name: 'Revenue ($B)',
  labels: ['FY21', 'FY22', 'FY23', 'FY24', 'FY25E'],
  values: [44.5, 46.7, 48.5, 51.4, 54.2]
}], {
  x: 0.3, y: 1.2, w: 9.4, h: 5.5,  // Full width for 4:3 slide
  chartColors: ['FF6B35'], showValue: true, lineSmooth: true,
  dataLabelFontSize: 11, catAxisLabelFontSize: 11, valAxisLabelFontSize: 11,
  title: 'Revenue Trend & Forecast', titleFontSize: 14, titleBold: true
});
```

---

## Financial Data Formatting

**Always use native PptxGenJS tables or charts - NEVER plain text prose or HTML tables.**

Use `slide.addTable()` for financial data (fits in bottom-left quadrant for 4:3 slide):
```javascript
// Add header with accent bar first
slide.addShape(pptx.shapes.RECTANGLE, {
  x: 0.3, y: 3.7, w: 0.08, h: 0.25, fill: { color: 'E31937' }
});
slide.addText('Key Financials & Valuation', {
  x: 0.45, y: 3.7, w: 4.5, h: 0.3, fontSize: 14, bold: true, fontFace: 'Arial'
});

// Financial data table
slide.addTable([
  [{ text: 'Metric', options: { bold: true, fill: '003366', color: 'FFFFFF' } },
   { text: 'FY24', options: { bold: true, fill: '003366', color: 'FFFFFF' } },
   { text: 'FY25E', options: { bold: true, fill: '003366', color: 'FFFFFF' } }],
  ['Revenue', '$51.4B', '$54.2B'],
  ['YoY Growth', '+6.0%', '+5.5%'],
  ['EBITDA', '$8.9B', '$9.5B'],
  ['EBITDA Margin', '17.3%', '17.5%'],
  ['EPS', '$3.42', '$3.75'],
  ['Market Cap', '$185B', '—'],
  ['EV/EBITDA', '12.5x', '11.7x']
], {
  x: 0.45, y: 4.1, w: 4.3, h: 3.0,  // Below header in bottom-left quadrant
  fontFace: 'Arial', fontSize: 10,
  border: { pt: 0.5, color: 'CCCCCC' },
  valign: 'middle',
  colW: [1.8, 1.25, 1.25]  // Column widths
});
```

❌ **Incorrect:** Plain text like `Note: FY2024 revenue growth +1.0%, Net Income $5.1B...`
❌ **Incorrect:** HTML tables that don't convert properly to PowerPoint

For projections, use Bear/Base/Bull case scenarios in structured tables.

---

## Quality Checklist

### First Page
- [ ] Title section with company name, ticker, industry
- [ ] Exactly 4 equal quadrants below title
- [ ] All bullets, no paragraphs, 1 line max each
- [ ] Financials in table or chart (not both)

### All Slides
- [ ] No text overflow or cutoff
- [ ] Consistent fonts and colors throughout
- [ ] Charts render correctly
- [ ] No placeholder text - all actual data
- [ ] Consistent scaling ($mm or $bn, not mixed)
- [ ] Sources cited
- [ ] Investment banking quality (GS/MS/JPM standard)

**Note:** Reference the **PPTX skill** for PowerPoint file creation.
