---
name: teaser
description: Draft anonymous one-page company teasers for sell-side M&A processes. Creates a compelling summary without revealing the company's identity, designed to gauge buyer interest before NDA execution. Triggers on "teaser", "blind teaser", "anonymous profile", "one-pager for process", or "draft teaser for sell-side".
---

# Teaser

## Workflow

### Step 1: Gather Inputs

- Company description (what they do, how they make money)
- Sector / industry
- Key financial metrics: revenue, EBITDA, growth rate, margins
- Geographic footprint
- Key selling points (3-5 highlights)
- What to anonymize vs. disclose
- Target buyer audience (strategic, financial, or both)

### Step 2: Teaser Structure

One page, professionally formatted:

**Header**
- Deal code name (e.g., "Project [Name]")
- Sector descriptor (e.g., "Leading Specialty Industrial Services Platform")
- "Confidential — For Discussion Purposes Only"

**Company Description** (2-3 sentences)
- What the company does, without naming it
- Market position (e.g., "a leading provider of...", "a top-3 player in...")
- Geography (region-level, not city-specific)

**Investment Highlights** (4-6 bullet points)
- Market leadership / positioning
- Revenue quality (recurring %, retention, diversification)
- Growth profile and trajectory
- Margin profile and expansion opportunity
- Management team strength
- Strategic value / synergy potential

**Financial Summary** (table or key metrics)

| Metric | Value |
|--------|-------|
| Revenue | $XXM |
| Revenue Growth | XX% CAGR |
| EBITDA | $XXM |
| EBITDA Margin | XX% |
| Employees | XXX |

**Transaction Overview** (2-3 sentences)
- What's being offered (100% sale, majority stake, growth equity)
- Indicative timeline
- Contact information for expressions of interest

### Step 3: Anonymization Check

Ensure the teaser doesn't inadvertently identify the company:
- No company name, brand names, or product names
- No specific city (use region: "Southeast US", "Midwest")
- No named customers or partners
- No employee count if it's too distinctive
- Revenue ranges instead of exact figures if the sector is small
- No logos, screenshots, or identifiable imagery

### Step 4: Output

- Word document (.docx) — one page, clean formatting
- PDF version for distribution
- Optional PowerPoint version (single slide)

## Important Notes

- The teaser's job is to generate interest, not close a deal — keep it tight and compelling
- Less is more — a good teaser makes buyers want to sign the NDA to learn more
- Use aspirational but accurate language — "leading", "differentiated", "high-growth" are fine if true
- Include enough financial detail to qualify serious buyers but not so much that tire-kickers waste your time
- Always have the client and legal review before distribution
- Track who receives the teaser — it becomes the outreach log for the process
