---
description: Scan the portfolio for the highest-leverage AI opportunities
argument-hint: "[path to quarterly materials folder, or company names]"
---

Load the `ai-readiness` skill and scan portfolio companies for AI leverage — per-company go / no-go gate, quick wins ranked by EBITDA impact across the portfolio, and replays that hit multiple companies at once.

If a folder or company list is provided, use it. Otherwise ask which companies to include and for their latest quarterly materials.
