---
description: Generate a due diligence checklist
argument-hint: "[company name]"
---

Load the `dd-checklist` skill and generate a comprehensive, sector-tailored due diligence checklist with status tracking.

If a company name is provided, use it. Otherwise ask the user for the target company and deal details.
