---
description: Prep for a diligence meeting or expert call
argument-hint: "[company name] [meeting type]"
---

Load the `dd-meeting-prep` skill and generate targeted questions, benchmarks, and red flags to probe.

If details are provided, use them. Otherwise ask for the company, meeting type (management presentation, expert call, customer reference), and topic focus.
