---
description: Draft an investment committee memo
argument-hint: "[company name]"
---

Load the `ic-memo` skill and draft a structured IC memo synthesizing due diligence findings, financial analysis, and deal terms.

If a company name is provided, use it. Otherwise ask the user for the target and available materials.
