---
description: Review portfolio company performance
argument-hint: "[company name or path to financial package]"
---

Load the `portfolio-monitoring` skill and analyze a portfolio company's performance against plan — KPIs, variances, and red flags.

If a company name or file is provided, use it. Otherwise ask the user for the portfolio company and financial data.
