---
description: Build IRR/MOIC sensitivity tables
argument-hint: "[company or deal parameters]"
---

Load the `returns-analysis` skill and model PE returns with sensitivity across entry multiple, leverage, exit multiple, and growth scenarios.

If deal parameters are provided, use them. Otherwise ask the user for entry EBITDA, valuation, and financing assumptions.
