---
description: Screen an inbound deal (CIM or teaser)
argument-hint: "[path to CIM/teaser file]"
---

Load the `deal-screening` skill and quickly evaluate an inbound deal against the fund's investment criteria.

If a file path is provided, use it. Otherwise ask the user for the deal materials or description.
