---
description: Source deals — discover companies and draft founder outreach
argument-hint: "[sector or criteria, e.g. 'industrial services in Texas $10-50M']"
---

Load the `deal-sourcing` skill and run the sourcing pipeline: discover target companies, check CRM for existing relationships, and draft personalized founder outreach emails.

If criteria are provided, use them. Otherwise ask the user for sector, size, geography, and deal parameters.
