---
description: Analyze unit economics (ARR cohorts, LTV/CAC, retention)
argument-hint: "[company name or path to data]"
---

Load the `unit-economics` skill and analyze customer economics, ARR cohorts, net retention, and revenue quality.

If a company or file is provided, use it. Otherwise ask the user for the target and available data.
