---
description: Build a post-acquisition value creation plan
argument-hint: "[company name]"
---

Load the `value-creation-plan` skill and structure a value creation roadmap with EBITDA bridge, 100-day plan, and KPI dashboard.

If a company name is provided, use it. Otherwise ask the user for the target company details.
