---
name: ai-readiness
description: Scan the portfolio for the highest-leverage AI opportunities and rank where to deploy operating-partner time. Ingests quarterly updates and financials across multiple portfolio companies, identifies quick wins at each, and stacks them into a single ranked action list. Use during quarterly portfolio reviews, annual planning, or when deciding which companies get AI investment first. Triggers on "AI readiness", "AI opportunity scan", "where should we deploy AI", "AI across the portfolio", "AI quick wins", or "which portcos are ready for AI".
---

# Portfolio AI Readiness

## Workflow

### Step 1: Connect to Portfolio Data

First, ask the user where the portfolio materials live. Don't assume — offer the options:

- **MCP servers** — data room, SharePoint, Google Drive, or a portfolio-ops database if one is connected
- **Local files** — a folder path on disk with quarterly decks, financials, board packs
- **File uploads** — drag PDFs, PowerPoint, or Excel directly into the conversation

Once connected, pull quarterly updates, board decks, and financials for the portfolio (or a subset). For each company, extract: sector, revenue, headcount by function, tech stack mentioned, and any AI/automation initiatives already in flight.

If the user provides a single company, still run the scan but skip the cross-portfolio ranking.

Ask up front if not obvious from materials:
- Hold period remaining per company (AI payback matters less 12 months from exit)
- Whether any portco has already deployed something that worked

### Step 2: Per-Company Scan

For each company, answer three gate questions. All three yes → **Go**. Any no → **Wait** with a note on what unblocks it.

1. **Is the data there?** Can they produce a clean input for the use case — customer list, invoice feed, contract repository — without a 6-month data project first?
2. **Is there an owner?** Someone on the management team who will drive this, not a sponsor who will "support" it.
3. **Can we pilot in 30 days?** One team, one workflow, off-the-shelf tooling. If the answer starts with "first we'd need to...", it's not a quick win.

Then identify the top 2-3 leverage points. Look for these patterns in the cost structure and operations:

**Back Office (usually fastest to pilot)**
- Invoice processing, AP/AR matching, expense categorization
- Contract abstraction — vendor agreements, leases, customer MSAs
- Month-end close: reconciliations, flux commentary, lender reporting first drafts

**Revenue / Front Office**
- RFP and proposal first drafts — big lever if revenue is project-based
- Sales call summaries and CRM hygiene
- Customer support ticket triage and first-response drafting
- Quoting for configured / complex products

**Operations (sector-dependent)**
- SOP and quality documentation generation
- Scheduling and dispatch (field services, logistics)
- Code generation and review (software portcos)

For each leverage point, capture in one line: what it replaces, FTE-hours/week saved (assume 30-50%, not 100%), and whether it's buy-off-the-shelf or needs a light build.

### Step 3: Rank Across the Portfolio

Stack every leverage point from every company into one list. Rank by:

1. **Dollar impact** — annualized EBITDA contribution (cost out + revenue lift, net of tool cost)
2. **Speed to value** — months to first measurable result
3. **Probability** — discount for data quality, change management risk, management team capability

Tiebreaker: favor opportunities with <18 months of hold period remaining — those need to move now or not at all.

Output the stack:

| Rank | Company | Opportunity | Est. EBITDA ($) | Months to Value | Gate | First Step |
|---|---|---|---|---|---|---|
| 1 | | | | | Go | |
| 2 | | | | | Go | |
| 3 | | | | | Wait — [blocker] | |

### Step 4: Find the Replays

The highest-leverage move in a portfolio is running one successful play at multiple companies. Scan for:

- **Same sector, same function** — two healthcare services portcos with manual prior-auth? One implementation, two deployments.
- **Same tool, different company** — if one portco already has a working invoice-processing setup, flag every other portco with >$Xm in AP volume as a fast follower.
- **Shared vendor leverage** — three portcos buying the same tool is a pricing conversation.

List each replay with the lead company (who proves it) and follower companies (who copy it).

### Step 5: Output

One page for the operating partner, structured for a portfolio review:

1. **Top 5 across the portfolio** — the ranked table from Step 3, with owner and 30-day first step
2. **Replays** — 2-3 playbooks that hit multiple companies at once
3. **Go / Wait by company** — one line each; for Waits, what unblocks them
4. **What we're NOT doing** — the opportunities that looked good on paper but failed a gate; saves the operating partner from relitigating them every quarter
5. **Aggregate EBITDA contribution** — total portfolio-wide AI opportunity, split Year 1 quick wins vs. Years 2-3 scale

## Important Notes

- **Rank by dollars, not excitement.** A boring AP automation that saves $400k at a $40m revenue company beats a flashy customer-facing chatbot every time.
- **The binding constraint is almost always data, not models.** If a company can't produce a clean customer list, AI isn't the first project — a data cleanup is. Say so plainly.
- **Off-the-shelf first.** Custom builds are slow, expensive, and fragile for companies without engineering depth. Favor tools they can buy and deploy.
- **Ownership is the real gate.** A quick win with no internal owner dies in 90 days. If no one on the management team wants it, mark it Wait regardless of the dollar size.
- **Hold period drives urgency.** A company 3 years from exit can afford a foundational data project. A company 12 months out needs something that shows up in the LTM EBITDA for the CIM — or skip it.
- **Failed pilots are signal.** If management already tried something and it didn't stick, find out why before proposing the same thing again.
