---
name: dd-checklist
description: Generate and track comprehensive due diligence checklists tailored to the target company's sector, deal type, and complexity. Covers all major workstreams with request lists, status tracking, and red flag escalation. Use when kicking off diligence, organizing a data room review, or tracking outstanding items. Triggers on "dd checklist", "due diligence tracker", "diligence request list", "what do we still need", or "data room review".
---

# Due Diligence Checklist

## Workflow

### Step 1: Scope the Diligence

Ask the user for:
- **Target company**: Name, sector, business model
- **Deal type**: Platform acquisition, add-on, growth equity, recap, carve-out
- **Deal size / complexity**: Determines depth of diligence
- **Key concerns**: Any known issues to prioritize (customer concentration, regulatory, environmental, etc.)
- **Timeline**: When is LOI / close targeted?

### Step 2: Generate Workstream Checklists

Generate a checklist across all major workstreams, tailored to the sector:

**Financial Due Diligence**
- Quality of earnings (QoE) — revenue and EBITDA adjustments
- Working capital analysis — normalized vs. actual
- Debt and debt-like items
- Capital expenditure (maintenance vs. growth)
- Tax structure and exposure
- Audit history and accounting policies
- Pro forma adjustments (run-rate, synergies)

**Commercial Due Diligence**
- Market size and growth (TAM/SAM/SOM)
- Competitive positioning and market share
- Customer analysis — concentration, retention, NPS
- Pricing power and contract structure
- Sales pipeline and backlog
- Go-to-market effectiveness

**Legal Due Diligence**
- Corporate structure and org chart
- Material contracts (customer, supplier, partnership)
- Litigation history and pending claims
- IP portfolio and protection
- Regulatory compliance
- Employment agreements and non-competes

**Operational Due Diligence**
- Management team assessment
- Organizational structure and key person risk
- IT systems and infrastructure
- Supply chain and vendor dependencies
- Facilities and real estate
- Insurance coverage

**HR / People Due Diligence**
- Org chart and headcount trends
- Compensation benchmarking
- Benefits and pension obligations
- Key employee retention risk
- Culture assessment
- Union/labor agreements

**IT / Technology Due Diligence** (for tech-enabled businesses)
- Technology stack and architecture
- Technical debt assessment
- Cybersecurity posture
- Data privacy compliance (GDPR, CCPA, SOC2)
- Product roadmap and R&D spend
- Scalability assessment

**Environmental / ESG** (where applicable)
- Environmental liabilities
- Regulatory compliance history
- ESG risks and opportunities

### Step 3: Status Tracking

For each item, track:

| Item | Workstream | Priority | Status | Owner | Notes |
|------|-----------|----------|--------|-------|-------|
| QoE report | Financial | P0 | Pending | | |
| Customer interviews | Commercial | P0 | In Progress | | 3 of 10 complete |

Status options: Not Started → Requested → Received → In Review → Complete → Red Flag

### Step 4: Red Flag Summary

Maintain a running list of red flags discovered during diligence:
- What was found
- Which workstream
- Severity (deal-breaker / significant / manageable)
- Mitigant or path to resolution
- Impact on valuation or deal terms

### Step 5: Output

- Excel workbook with tabs per workstream (default)
- Summary dashboard: % complete by workstream, outstanding items, red flags
- Weekly status update format for deal team

## Sector-Specific Additions

Automatically add relevant items based on sector:
- **Software/SaaS**: ARR quality, cohort analysis, hosting costs, SOC2
- **Healthcare**: Regulatory approvals, reimbursement risk, payor mix
- **Industrial**: Equipment condition, environmental remediation, safety record
- **Financial services**: Regulatory capital, compliance history, credit quality
- **Consumer**: Brand health, channel mix, seasonality, inventory management

## Important Notes

- Prioritize P0 items that are gating to LOI or close
- Flag items where the seller is slow to respond — may indicate issues
- Cross-reference data room contents against the checklist to identify gaps
- Update the checklist as diligence progresses — it's a living document
