---
name: dd-meeting-prep
description: Prepare for due diligence meetings — management presentations, expert network calls, customer references, and advisor sessions. Generates targeted question lists, benchmarks to reference, and red flags to probe. Use before any diligence meeting or call. Triggers on "prep for management meeting", "diligence call prep", "expert call questions", "customer reference questions", or "meeting prep for [company]".
---

# Diligence Meeting Prep

## Workflow

### Step 1: Meeting Context

Ask the user for:
- **Meeting type**: Management presentation, expert call, customer reference, advisor check-in, site visit
- **Attendees**: Who from the target company or third party
- **Topic focus**: Full business overview, or specific workstream (financial, commercial, operational, tech)
- **What you already know**: Prior meetings, CIM, data room findings
- **Key concerns**: Specific issues to probe

### Step 2: Generate Question List

Organize questions by priority and topic. Structure depends on meeting type:

#### Management Presentation
**Business Overview (warm-up)**
- Walk us through the founding story and key milestones
- How do you describe the business to someone unfamiliar with the space?
- What are you most proud of? What would you do differently?

**Revenue & Growth**
- Walk us through revenue by customer/segment/geography
- What's driving growth? Price vs. volume vs. new customers
- What does the sales cycle look like? How has win rate trended?
- Where do you see the biggest growth opportunities in the next 3-5 years?

**Competitive Positioning**
- Who do you lose deals to and why?
- What's your moat? How defensible is it?
- How do customers evaluate you vs. alternatives?

**Operations & Team**
- Walk us through the org chart — who are the key people?
- What roles are you hiring for? What's been hardest to fill?
- What keeps you up at night operationally?

**Financial Deep-Dive**
- Walk us through the margin bridge — what's changed and why?
- Any one-time or non-recurring items we should understand?
- How do you think about capex — maintenance vs. growth?
- Working capital seasonality?

**Forward Look**
- Walk us through the budget/plan for next year
- What assumptions are you most/least confident in?
- What would need to go right/wrong to significantly beat/miss plan?

#### Expert Network Call
- How do you view [company]'s positioning in the market?
- What are the secular trends driving this space?
- Who are the strongest competitors and why?
- What risks should an investor be aware of?
- If you were buying this business, what would you diligence most carefully?

#### Customer Reference Call
- How did you find [company] and why did you choose them?
- What alternatives did you evaluate?
- What do they do well? Where could they improve?
- How likely are you to renew/expand? What would change that?
- If they raised prices 10-20%, how would you react?

### Step 3: Benchmarks & Context

For each key topic, provide relevant benchmarks:
- Industry growth rates and margin profiles
- Comparable company metrics (if comps analysis exists in session)
- Data points from the CIM or data room that warrant follow-up
- Discrepancies between different data sources to clarify

### Step 4: Red Flags to Probe

Based on what's known, flag specific areas to dig into:
- Inconsistencies in the CIM or financials
- Customer concentration or churn signals
- Management team gaps or recent departures
- Unusual accounting treatments
- Missing data room items

### Step 5: Output

One-page meeting prep doc:
1. **Meeting logistics**: Who, when, where, duration
2. **Objectives**: Top 3 things you need to learn from this meeting
3. **Question list**: Prioritized, grouped by topic (star the must-asks)
4. **Benchmarks**: Key numbers to reference
5. **Red flags**: Specific items to probe
6. **Follow-up items**: What to request after the meeting

## Important Notes

- Lead with open-ended questions — let management talk, then follow up on specifics
- Don't lead the witness — ask neutral questions, not "isn't it true that..."
- Take notes on body language and confidence levels, not just answers
- Always end with: "What haven't we asked about that we should?"
- Keep the question list to 15-20 max — you won't get through more in a 60-90 min session
