---
name: deal-screening
description: Quickly screen inbound deal flow — CIMs, teasers, and broker materials — against the fund's investment criteria. Extracts key deal metrics, runs a pass/fail framework, and outputs a one-page screening memo. Use when reviewing new deal flow, triaging inbound materials, or deciding whether to take a first call. Triggers on "screen this deal", "review this CIM", "should we look at this", "triage this teaser", or "deal screening".
---

# Deal Screening

## Workflow

### Step 1: Extract Deal Facts

From the provided CIM, teaser, or description, extract:

- **Company**: Name, location, sector/subsector
- **Description**: What they do (1-2 sentences)
- **Financials**: Revenue, EBITDA, margins, growth rate
- **Deal type**: Platform, add-on, recap, minority, carve-out
- **Asking price / valuation**: Multiple, enterprise value if stated
- **Seller motivation**: Why selling now
- **Management**: Rolling or exiting
- **Key customers**: Concentration risk
- **Key risks**: Obvious red flags

### Step 2: Screen Against Criteria

Apply the fund's investment criteria (ask user if not known):

| Criterion | Target | Actual | Pass/Fail |
|-----------|--------|--------|-----------|
| Revenue range | | | |
| EBITDA range | | | |
| EBITDA margin | | | |
| Growth profile | | | |
| Sector fit | | | |
| Geography | | | |
| Deal size / EV | | | |
| Valuation (x EBITDA) | | | |
| Customer concentration | | | |
| Management continuity | | | |

### Step 3: Quick Assessment

Provide a 3-part assessment:

1. **Verdict**: Pass / Further Diligence / Hard Pass
2. **Bull case** (2-3 bullets): Why this could be a good deal
3. **Bear case** (2-3 bullets): Key risks and concerns
4. **Key questions**: What you'd need to answer on a first call

### Step 4: Output

One-page screening memo suitable for sharing with partners or an IC quick screen.

## Important Notes

- Speed matters — screening should take minutes, not hours
- Be direct about red flags. Don't bury concerns
- If financials seem inconsistent or incomplete, flag it explicitly
- Ask for the fund's criteria upfront if this is the first screening
- Save screening criteria in memory for future deals once confirmed
