---
name: value-creation-plan
description: Structure post-acquisition value creation plans with revenue, cost, and operational levers mapped to an EBITDA bridge. Includes 100-day priorities, KPI targets, and accountability frameworks. Use when planning post-close execution, preparing operating partner materials, or building a board-ready value creation roadmap. Triggers on "value creation plan", "100-day plan", "post-close plan", "EBITDA bridge", "operating plan", or "value creation levers".
---

# Value Creation Plan

## Workflow

### Step 1: Baseline Assessment

Understand the starting point:
- Current revenue, EBITDA, and margins
- Organizational structure and capabilities
- Key operational metrics by function
- Management team strengths and gaps
- Quick wins already identified during diligence

### Step 2: Value Creation Levers

Map all levers to an EBITDA bridge over the hold period:

#### Revenue Growth Levers
- **Organic growth**: Price increases, volume growth, market expansion
- **Cross-sell / upsell**: New products to existing customers
- **New market entry**: Geographic expansion, new verticals, new channels
- **Sales force effectiveness**: Hire reps, improve conversion, shorten cycle
- **M&A / add-ons**: Bolt-on acquisitions to add revenue and capabilities

For each lever:
- Current state → Target state
- Revenue impact ($)
- Timeline to impact
- Investment required
- Confidence level (high/medium/low)

#### Margin Expansion Levers
- **Pricing optimization**: Price increases, mix shift, bundling
- **COGS reduction**: Procurement savings, supplier consolidation, automation
- **OpEx optimization**: Overhead reduction, shared services, offshoring
- **Technology investment**: Automation, systems integration, data analytics
- **Scale leverage**: Fixed cost leverage as revenue grows

#### Strategic / Multiple Expansion
- **Platform building**: Add-on acquisitions, tuck-ins
- **Recurring revenue shift**: Move from project to recurring/subscription
- **Market positioning**: Category leadership, brand building
- **Management upgrades**: Key hires to professionalize the business
- **ESG / governance**: Board formation, reporting improvements

### Step 3: EBITDA Bridge

Build the walk from current to target EBITDA:

| Lever | Year 1 | Year 2 | Year 3 | Year 4 | Year 5 |
|-------|--------|--------|--------|--------|--------|
| Base EBITDA | | | | | |
| Organic revenue growth | | | | | |
| Pricing | | | | | |
| Add-on M&A | | | | | |
| COGS savings | | | | | |
| OpEx optimization | | | | | |
| Technology investment | | | | | |
| **Pro Forma EBITDA** | | | | | |
| **Margin** | | | | | |

### Step 4: 100-Day Plan

Prioritize the first 100 days post-close:

**Days 1-30: Stabilize & Assess**
- Management alignment and retention (sign employment agreements, set comp)
- Quick wins — pricing, obvious cost cuts, low-hanging fruit
- Detailed operational assessment by function
- Customer communication plan
- Set up reporting and KPI dashboards

**Days 31-60: Plan & Initiate**
- Finalize strategic plan and communicate to organization
- Launch top 3-5 value creation initiatives
- Begin add-on M&A pipeline development
- Hire for critical gaps
- Implement new reporting cadence (weekly flash, monthly review, quarterly board)

**Days 61-100: Execute & Measure**
- First results from quick-win initiatives
- First board meeting with operating metrics
- Progress report on each value creation lever
- Adjust plan based on early learnings

### Step 5: KPI Dashboard

Define the metrics that will track value creation:

| KPI | Current | Year 1 Target | Owner | Reporting Frequency |
|-----|---------|---------------|-------|-------------------|
| Revenue | | | CEO | Monthly |
| EBITDA | | | CFO | Monthly |
| EBITDA margin | | | CFO | Monthly |
| New customer wins | | | CRO | Weekly |
| Net retention | | | CRO | Monthly |
| Employee turnover | | | CHRO | Monthly |
| Cash conversion | | | CFO | Monthly |

### Step 6: Output

- Word document or PowerPoint with:
  - Executive summary (1 page)
  - EBITDA bridge chart
  - Value creation levers detail (1 page per lever)
  - 100-day plan timeline
  - KPI dashboard
  - Accountability matrix (who owns what)
- Excel model backing the EBITDA bridge

## Important Notes

- Be realistic about timing — most PE value creation takes 12-24 months to show in financials
- Quick wins matter for momentum and credibility, but don't over-rotate on cost cuts at the expense of growth
- Management buy-in is critical — co-develop the plan, don't impose it
- Track initiative-level P&L impact, not just top-line EBITDA — you need to know what's working
- Add-on M&A is often the largest value creation lever — start the pipeline on Day 1
- Always pressure-test assumptions with operating partners or industry experts
